# Changelog

All notable changes to this plugin are documented in this file.

## Unreleased

- aligned the repository with the current Claude plugin structure around `.claude-plugin/plugin.json`, `skills/`, and `.mcp.json`
- added Claude-facing installation and connector documentation
- converted command-style workflows into `SKILL.md`-based workflows under `skills/`
- bundled the main Zoom MCP server configuration in `.mcp.json`
- removed the Whiteboard MCP server from the bundled plugin surface
- tightened skill metadata and reduced maintainer-facing wording in user-facing docs
