# Distribution Methods

Zoom Cobrowse supports CDN and npm-based integrations, depending on your architecture.

Choose based on:

- how much UI control you need,
- whether you host your own agent experience,
- your deployment and CSP constraints.

See:
- [Get Started](../get-started.md)
- [Features (official)](../references/features-official.md)
