# JWT Authentication

Generate Cobrowse JWTs server-side using your SDK key and SDK secret.

Guidelines:

- Never expose SDK secret client-side.
- Issue short-lived tokens.
- Generate different tokens for customer and agent roles.

See:
- [Authorization (official)](../references/authorization-official.md)
- [Get Started](../references/get-started-official.md)
