# Agent Integration

Agent integration joins an active customer session by PIN using an agent-role token.

See:
- [Get Started](../get-started.md)
- [Authorization (official)](../references/authorization-official.md)
