# Annotation Tools

Enable annotation settings during SDK initialization to allow drawing and highlighting.

See:
- [Features (official)](../references/features-official.md)
- [API (official)](../references/api-official.md)
