# Auto-Reconnection

Implement reconnection handlers for transient network interruptions and refresh scenarios.

See:
- [Get Started](../get-started.md)
- [Features (official)](../references/features-official.md)
