# BYOP Custom PIN

Bring Your Own PIN mode lets you control PIN generation/format in your own application flow.

See:
- [Authorization (official)](../references/authorization-official.md)
- [Get Started](../get-started.md)
