# Customer Integration

Customer-side integration should initialize the SDK, fetch a server-generated token, then start a session.

See:
- [Get Started](../get-started.md)
- [API (official)](../references/api-official.md)
