# Multi-Tab Persistence

Cobrowse sessions can continue across tabs when configured correctly and browser constraints are met.

See:
- [Features (official)](../references/features-official.md)
- [Get Started](../get-started.md)
