# Privacy Masking

Configure masking selectors for sensitive customer fields so agents cannot view protected values.

See:
- [Features (official)](../references/features-official.md)
- [Get Started](../get-started.md)
