# Remote Assist

Remote assist allows approved agent interactions (for example, scrolling) during active sessions.

See:
- [Features (official)](../references/features-official.md)
- [API (official)](../references/api-official.md)
