# Session Events

Use SDK session events to track lifecycle transitions and update your UI accordingly.

See:
- [API (official)](../references/api-official.md)
- [Features (official)](../references/features-official.md)
