# API Reference

This local reference points to the official Cobrowse API docs.

- [API (official)](api-official.md)
