# API (Reference)

Canonical source:

- [API (official)](api-official.md)
