# Authorization (Reference)

Canonical source:

- [Authorization (official)](authorization-official.md)
