# Error Codes

Use the official Cobrowse docs and API behavior notes for code-level troubleshooting.

- [Get Started (official)](get-started-official.md)
- [API (official)](api-official.md)
