# Get Started (Reference)

Canonical source:

- [Get Started (official)](get-started-official.md)
