# Session Events Reference

Event names and payload behavior are covered in official Cobrowse API documentation.

- [API (official)](api-official.md)
