# Settings Reference

Initialization and runtime settings are documented in the official Cobrowse references.

- [Features (official)](features-official.md)
- [API (official)](api-official.md)
