# Browser Compatibility

Validate your supported browser matrix and test privacy/cookie constraints that may affect sessions.

See:
- [Features (official)](../references/features-official.md)
- [Get Started](../get-started.md)
