# CORS and CSP

For browser integrations:

- allow required Zoom domains in CSP,
- avoid blocking SDK/script origins,
- validate iframe embedding and cross-origin constraints.

See:
- [Get Started](../get-started.md)
- [Get Started (official)](../references/get-started-official.md)
