# Error Codes Troubleshooting

Use official API guidance and startup diagnostics to map error behavior.

See:
- [Error Codes Reference](../references/error-codes.md)
- [API (official)](../references/api-official.md)
