---
name: contact-center/android
description: "Zoom Contact Center SDK for Android. Use for native Android chat/video/ZVA/scheduled callback integrations, campaign mode, service lifecycle, and rejoin handling."
user-invocable: false
triggers:
  - "contact center android"
  - "zcc android"
  - "zoomccinterface android"
  - "zoomccchatservice"
  - "zoomccvideoservice"
  - "releasezoomccservice"
  - "android rejoin"
---

# Zoom Contact Center SDK - Android

Official docs:
- https://developers.zoom.us/docs/contact-center/android/
- https://marketplacefront.zoom.us/sdk/contact/android/index.html

## Quick Links

1. [concepts/sdk-lifecycle.md](concepts/sdk-lifecycle.md)
2. [examples/service-patterns.md](examples/service-patterns.md)
3. [references/android-reference-map.md](references/android-reference-map.md)
4. [troubleshooting/common-issues.md](troubleshooting/common-issues.md)

## SDK Surface Summary

- SDK manager: `ZoomCCInterface`
- Channel services:
- `getZoomCCChatService()`
- `getZoomCCVideoService()`
- `getZoomCCZVAService()`
- `getZoomCCScheduledCallbackService()`
- Campaign support via web campaign service and campaign metadata.

## Hard Guardrails

- Initialize SDK in `Application.onCreate`.
- Use `ZoomCCItem` to define channel + identifiers.
- Use `entryId` for chat/video/ZVA.
- Use `apiKey` for scheduled callback and campaign mode.
- Release services on teardown.

## Common Chains

- Contact Center app and engagement context: [../../zoom-apps-sdk/SKILL.md](../../zoom-apps-sdk/SKILL.md)
- Contact Center API automation: [../../rest-api/SKILL.md](../../rest-api/SKILL.md)

## Operations

- [RUNBOOK.md](RUNBOOK.md) - 5-minute preflight and debugging checklist.
