# Android Reference Map

Primary reference:
- https://marketplacefront.zoom.us/sdk/contact/android/index.html

## Core Types

- `ZoomCCInterface`
- `ZoomCCItem`
- `ZoomCCContext`
- `ZoomCCService`
- `ZoomCCChatService`
- `ZoomCCVideoService`
- `ZoomCCScheduledCallbackService`

## Listener Types

- `ZoomCCServiceListener`
- `ZoomCCChatListener`
- `ZoomCCVideoListener`

## Enums

- `ZoomCCIInterfaceType`
- `ClientEvent`
- `IMStatus`
- `CCServerType`
- `VideoPreviewOption`

## Common Methods

- SDK init/context:
- `ZoomCCInterface.init(...)`
- `ZoomCCInterface.setContext(...)`
- service factory:
- `getZoomCCChatService()`
- `getZoomCCVideoService()`
- `getZoomCCZVAService()`
- `getZoomCCScheduledCallbackService()`
- service lifecycle:
- `init(item)`, `login()`, `logoff()`, `fetchUI()`
- engagement control:
- `endChat()`, `endVideo()`
- release:
- `releaseZoomCCService(key)`

## Deprecation Notes

- Review `deprecated.html` in each SDK version package.
- Keep runtime guards for enum/value additions and optional callbacks.

