---
name: contact-center/ios
description: "Zoom Contact Center SDK for iOS. Use for native iOS chat/video/ZVA/scheduled callback integrations, app lifecycle bridging, rejoin flow, and callback handling."
user-invocable: false
triggers:
  - "contact center ios"
  - "zcc ios"
  - "zoomccinterface ios"
  - "handleRejoinVideoOpenURL"
  - "zoomccservicedelegate"
  - "scheduled callback ios"
---

# Zoom Contact Center SDK - iOS

Official docs:
- https://developers.zoom.us/docs/contact-center/ios/
- https://marketplacefront.zoom.us/sdk/contact/ios/index.html

## Quick Links

1. [concepts/sdk-lifecycle.md](concepts/sdk-lifecycle.md)
2. [examples/service-patterns.md](examples/service-patterns.md)
3. [references/ios-reference-map.md](references/ios-reference-map.md)
4. [troubleshooting/common-issues.md](troubleshooting/common-issues.md)

## SDK Surface Summary

- Manager: `ZoomCCInterface.sharedInstance()`
- Context: `ZoomCCContext`
- Items: `ZoomCCItem`
- Services:
- `chatService`
- `zvaService`
- `videoService`
- `scheduledCallbackService`

## Hard Guardrails

- Set `ZoomCCContext` before channel operations.
- Forward app lifecycle calls (`appDidBecomeActive`, `appDidEnterBackgroud`, `appWillResignActive`, `appWillTerminate`).
- Use item-based initialization for channels.
- Keep rejoin URL handling connected to the video service path.

## Common Chains

- Contact Center apps in Zoom client: [../../zoom-apps-sdk/SKILL.md](../../zoom-apps-sdk/SKILL.md)
- OAuth and identity: [../../oauth/SKILL.md](../../oauth/SKILL.md)

## Operations

- [RUNBOOK.md](RUNBOOK.md) - 5-minute preflight and debugging checklist.
