# Contact Center Web 5-Minute Preflight Runbook

Use this before deep debugging.

## Skill Doc Standard Note

- Skill entrypoint is `SKILL.md`.
- This runbook is an operational convention (recommended), not a required skill file.
- SDK/API names can drift by version; validate current names against docs/raw-docs before release.

## 1) Confirm Integration Surface

- Confirm channel target and integration mode for Web.
- Contact Center app path and web embed path have different lifecycle rules.
- For mobile SDKs, verify native service lifecycle and listener registration order.

## 2) Confirm Required Credentials

- `entryId` for chat/video/ZVA entry points.
- `apiKey` for scheduled callback and campaign/tag use cases.
- If in-client app behavior is needed, verify Zoom App credentials and required scopes.

## 3) Confirm Lifecycle Order

1. Initialize SDK context early.
2. Get channel service and register listeners/delegates before actions.
3. Authenticate/login where required.
4. Start/fetch channel UI and handle engagement status transitions.

## 4) Confirm Event/State Handling

- Track state by `engagementId`; do not assume single engagement forever.
- Handle context-switch events without losing draft/chat workflow state.
- Keep service/channel state isolated per active engagement.

## 5) Confirm Cleanup + Upgrade Posture

- End channel session and release service resources cleanly.
- Forward app lifecycle callbacks for iOS integrations.
- Re-check release notes for renamed/deprecated methods before upgrades.

## 6) Quick Probes

- Engagement context/status APIs return valid values.
- Start/end flow works once end-to-end for target channel.
- Listener callbacks fire on switch/end events without stale state.

## 7) Fast Decision Tree

- UI does not open -> invalid `entryId`/`apiKey` or missing init/listener sequence.
- Events missing -> listener registered too late or detached unexpectedly.
- Rejoin/resume fails -> lifecycle callbacks or deep-link/scheme config mismatch.

## 8) Source Checkpoints

### Official docs

- https://developers.zoom.us/docs/contact-center/web/
- https://developers.zoom.us/docs/contact-center/web/sdk-reference/

### Raw docs in repo

- `raw-docs/developers.zoom.us/docs/contact-center/web/`
