---
name: contact-center/web
description: "Zoom Contact Center SDK for Web. Use for web chat/video/campaign embeds, engagement event handling, app-context integrations, and Smart Embed postMessage workflows."
user-invocable: false
triggers:
  - "contact center web"
  - "zcc web sdk"
  - "getengagementcontext web"
  - "onengagementcontextchange"
  - "contact center smart embed"
  - "zcc-init-config-request"
---

# Zoom Contact Center SDK - Web

Official docs:
- https://developers.zoom.us/docs/contact-center/web/
- https://developers.zoom.us/docs/contact-center/web/sdk-reference/

## Quick Links

1. [concepts/lifecycle-and-events.md](concepts/lifecycle-and-events.md)
2. [examples/app-context-and-state.md](examples/app-context-and-state.md)
3. [references/web-reference-map.md](references/web-reference-map.md)
4. [troubleshooting/common-issues.md](troubleshooting/common-issues.md)

## Integration Modes

1. Contact Center App in Zoom client:
- Zoom Apps SDK engagement APIs/events.

2. External website embed:
- Campaign SDK/web scripts (`zoomCampaignSdk` pattern).
- Video client initialization pattern.

3. Smart Embed:
- iframe + `postMessage` event contract.

## Hard Guardrails

- For campaign SDK, gate calls behind `zoomCampaignSdk:ready`.
- Persist state by `engagementId`.
- Expect context switching and background app behavior.
- Validate CSP and allow-list settings before debugging logic.

## Chaining

- For in-client app APIs and auth flows: [../../zoom-apps-sdk/SKILL.md](../../zoom-apps-sdk/SKILL.md)
- For identity and OAuth: [../../oauth/SKILL.md](../../oauth/SKILL.md)
- For cobrowse workflow: [../../cobrowse-sdk/SKILL.md](../../cobrowse-sdk/SKILL.md)

## Operations

- [RUNBOOK.md](RUNBOOK.md) - 5-minute preflight and debugging checklist.
