# Zoom Phone Smart Embed CRM Integration

Build CRM communication workflows by combining Zoom Phone Smart Embed, OAuth-authenticated Phone APIs, and webhook/event ingestion.

## Skills Needed

- `phone` (primary)
- `zoom-oauth`
- `zoom-rest-api`
- `zoom-webhooks`

## Core Architecture

1. Authenticate users/admins with OAuth.
2. Embed Zoom Phone in CRM side panel.
3. Capture Smart Embed events and correlate to CRM records.
4. Fetch call history/call element details from Phone APIs.
5. Store call outcomes, notes, and follow-up tasks.

## High-Value Use Cases

- Click-to-call from account/contact table.
- Post-call disposition and notes sync.
- SMS follow-up with status tracking.
- Real-time supervisor dashboards using webhook updates.

## Where to Go Next

- `../../phone/SKILL.md`
- `../../phone/RUNBOOK.md`
- `../../phone/references/deprecations-and-migrations.md`
