---
name: build-zoom-meeting-sdk-app
description: Reference skill for Zoom Meeting SDK. Use after routing to a meeting-embed workflow when implementing real Zoom meeting joins, platform-specific SDK behavior, auth and join flows, waiting room issues, or meeting bot patterns.
triggers:
  - "embed meeting"
  - "embed zoom meeting"
  - "integrate meeting"
  - "meeting in web app"
  - "meeting in website"
  - "add zoom to website"
  - "meeting sdk"
  - "join meeting programmatically"
  - "meeting bot"
  - "bot joins meeting"
  - "joining meeting timeout"
  - "join meeting failed"
  - "waiting room"
  - "hide meeting info"
  - "hide meeting password"
---

# /build-zoom-meeting-sdk-app

Background reference for embedded Zoom meetings across web, mobile, desktop, and Linux bot environments. Prefer `build-zoom-meeting-app` or `build-zoom-bot` first, then route here for platform detail.

# Zoom Meeting SDK

Embed the full Zoom meeting experience into web, mobile, desktop, and headless integrations.

## Hard Routing Guardrail (Read First)

- If the user asks to embed/join meetings inside their app UI, route to Meeting SDK implementation.
- Do not switch to REST-only meeting link flow unless the user explicitly asks for meeting resource management or browser `join_url` links.
- Meeting SDK join path requires SDK signature + SDK join call; REST `join_url` is not a Meeting SDK join payload.

## Prerequisites

- Zoom app with Meeting SDK credentials
- SDK Key and Secret from Marketplace
- Platform-specific development environment (Web, Android, iOS, macOS, Unreal, Electron, Linux, or Windows)

> **Need help with OAuth or signatures?** See the **[zoom-oauth](../oauth/SKILL.md)** skill for authentication flows.

> **Need pre-join diagnostics on web?** Use **[probe-sdk](../probe-sdk/SKILL.md)** before Meeting SDK init/join to gate low-readiness devices/networks.

> **Start troubleshooting fast:** Use the **[5-Minute Runbook](RUNBOOK.md)** before deep debugging.

## Quick Start (Web - Client View via CDN)

```html
<script src="https://source.zoom.us/3.1.6/lib/vendor/react.min.js"></script>
<script src="https://source.zoom.us/3.1.6/lib/vendor/react-dom.min.js"></script>
<script src="https://source.zoom.us/3.1.6/lib/vendor/redux.min.js"></script>
<script src="https://source.zoom.us/3.1.6/lib/vendor/redux-thunk.min.js"></script>
<script src="https://source.zoom.us/3.1.6/lib/vendor/lodash.min.js"></script>
<script src="https://source.zoom.us/3.1.6/zoom-meeting-3.1.6.min.js"></script>

<script>
// CDN provides ZoomMtg (Client View - full page)
// For ZoomMtgEmbedded (Component View), use npm instead

ZoomMtg.preLoadWasm();
ZoomMtg.prepareWebSDK();

ZoomMtg.init({
  leaveUrl: window.location.href,
  patchJsMedia: true,
  disableCORP: !window.crossOriginIsolated,
  success: function() {
    ZoomMtg.join({
      sdkKey: 'YOUR_SDK_KEY',
      signature: 'YOUR_SIGNATURE',  // Generate server-side!
      meetingNumber: 'MEETING_NUMBER',
      userName: 'User Name',
      passWord: '',  // Note: camelCase with capital W
      success: function(res) { console.log('Joined'); },
      error: function(err) { console.error(err); }
    });
  },
  error: function(err) { console.error(err); }
});
</script>
```

## Critical Notes (Web)

### 1. CDN vs npm - Different APIs!

| Distribution | Global Object | View Type | API Style |
|--------------|---------------|-----------|-----------|
| CDN (`zoom-meeting-{ver}.min.js`) | `ZoomMtg` | Client View (full-page) | Callbacks |
| npm (`@zoom/meetingsdk`) | `ZoomMtgEmbedded` | Component View (embeddable) | Promises |

### 2. Backend Required for Production

**Never expose SDK Secret in client code.** Generate signatures server-side:

```javascript
// server.js (Node.js example)
const KJUR = require('jsrsasign');

app.post('/api/signature', (req, res) => {
  const { meetingNumber, role } = req.body;
  const iat = Math.floor(Date.now() / 1000) - 30;
  const exp = iat + 60 * 60 * 2;
  
  const header = { alg: 'HS256', typ: 'JWT' };
  const payload = {
    sdkKey: process.env.ZOOM_SDK_KEY,
    mn: String(meetingNumber).replace(/\D/g, ''),
    role: parseInt(role, 10),
    iat, exp, tokenExp: exp
  };
  
  const signature = KJUR.jws.JWS.sign('HS256',
    JSON.stringify(header),
    JSON.stringify(payload),
    process.env.ZOOM_SDK_SECRET
  );
  
  res.json({ signature, sdkKey: process.env.ZOOM_SDK_KEY });
});
```

### 3. CSS Conflicts - Avoid Global Resets

Global `* { margin: 0; }` breaks Zoom's UI. Scope your styles:

```css
/* BAD */
* { margin: 0; padding: 0; }

/* GOOD */
.your-app, .your-app * { box-sizing: border-box; }
```

### 4. Client View Toolbar Cropping Fix

If toolbar falls off screen, scale down the Zoom UI:

```css
#zmmtg-root {
  position: fixed !important;
  top: 0 !important;
  left: 0 !important;
  right: 0 !important;
  bottom: 0 !important;
  width: 100vw !important;
  height: 100vh !important;
  /* Critical for SPAs (React/Next/etc): ensure Zoom UI isn't behind your app shell/overlays. */
  z-index: 9999 !important;
  transform: scale(0.95) !important;
  transform-origin: top center !important;
}
```

### 5. Hide Your App When Meeting Starts

Client View takes over full page. Hide your UI:

```javascript
// In ZoomMtg.init success callback:
document.documentElement.classList.add('meeting-active');
document.body.classList.add('meeting-active');
```

```css
body.meeting-active .your-app { display: none !important; }
body.meeting-active { background: #000 !important; }
```

## UI Options (Web)

Meeting SDK provides **Zoom's UI with customization options**:

| View | Description |
|------|-------------|
| **Component View** | Extractable, customizable UI - embed meeting in a div |
| **Client View** | Full-page Zoom UI experience |

**Note**: Unlike Video SDK where you build the UI from scratch, Meeting SDK uses Zoom's UI as the base with customization on top.

## Key Concepts

| Concept | Description |
|---------|-------------|
| SDK Key/Secret | Credentials from Marketplace |
| Signature | JWT signed with SDK Secret |
| Component View | Extractable, customizable UI (Web) |
| Client View | Full-page Zoom UI (Web) |

## Detailed References

### Platform Guides
- **[android/SKILL.md](android/SKILL.md)** - Android SDK (default/custom UI, join/start/auth lifecycle, mobile integration)
- **[android/references/android-reference-map.md](android/references/android-reference-map.md)** - Android API surface map and drift watchpoints
- **[ios/SKILL.md](ios/SKILL.md)** - iOS SDK (default/custom UI, join/start/auth lifecycle, mobile integration)
- **[ios/references/ios-reference-map.md](ios/references/ios-reference-map.md)** - iOS API surface map and drift watchpoints
- **[macos/SKILL.md](macos/SKILL.md)** - macOS SDK (desktop default/custom UI, service controllers, host flows)
- **[macos/references/macos-reference-map.md](macos/references/macos-reference-map.md)** - macOS API surface map and drift watchpoints
- **[unreal/SKILL.md](unreal/SKILL.md)** - Unreal Engine wrapper (C++/Blueprint wrapper behavior and SDK mapping)
- **[unreal/references/unreal-reference-map.md](unreal/references/unreal-reference-map.md)** - Unreal wrapper reference map and version-lag notes
- **[references/android.md](references/android.md)** - Android pointer doc for fast routing from broad Meeting SDK queries
- **[references/ios.md](references/ios.md)** - iOS pointer doc for fast routing from broad Meeting SDK queries
- **[references/macos.md](references/macos.md)** - macOS pointer doc for fast routing from broad Meeting SDK queries
- **[references/unreal.md](references/unreal.md)** - Unreal pointer doc for fast routing from broad Meeting SDK queries
- **[linux/SKILL.md](linux/SKILL.md)** - Linux SDK headless bot skill entrypoint
- **[linux/linux.md](linux/linux.md)** - Linux SDK (C++ headless bots, raw media access)
- **[linux/references/linux-reference.md](linux/references/linux-reference.md)** - Linux dependencies, Docker, troubleshooting
- **[react-native/SKILL.md](react-native/SKILL.md)** - React Native SDK (iOS/Android wrapper, join/start flows, bridge setup)
- **[react-native/SKILL.md](react-native/SKILL.md)** - React Native complete navigation
- **[electron/SKILL.md](electron/SKILL.md)** - Electron SDK (desktop wrapper, auth/join flows, module controllers, raw data)
- **[electron/SKILL.md](electron/SKILL.md)** - Electron complete navigation
- **[windows/SKILL.md](windows/SKILL.md)** - Windows SDK (C++ desktop applications, raw media access)
- **[windows/references/windows-reference.md](windows/references/windows-reference.md)** - Windows dependencies, Visual Studio setup, troubleshooting
- **[web/references/web.md](web/references/web.md)** - Web SDK (Component + Client View)
- **[web/references/web-tracking-id.md](web/references/web-tracking-id.md)** - Tracking ID configuration

### Features
- **[references/authorization.md](references/authorization.md)** - SDK JWT generation
- **[references/bot-authentication.md](references/bot-authentication.md)** - ZAK vs OBF vs JWT tokens for bots
- **[references/breakout-rooms.md](references/breakout-rooms.md)** - Programmatic breakout room management
- **[references/ai-companion.md](references/ai-companion.md)** - AI Companion controls in meetings
- **[references/webinars.md](references/webinars.md)** - Webinar SDK features
- **[references/forum-top-questions.md](references/forum-top-questions.md)** - Common forum question patterns (what to cover)
- **[references/triage-intake.md](references/triage-intake.md)** - What to ask first (turn vague reports into answers)
- **[references/signature-playbook.md](references/signature-playbook.md)** - Signature/root-cause playbook
- **[references/multiple-meetings.md](references/multiple-meetings.md)** - Joining multiple meetings / multiple instances
- **[references/troubleshooting.md](references/troubleshooting.md)** - Common issues and solutions

## Sample Repositories

### Official (by Zoom)

| Type | Repository | Stars |
|------|------------|-------|
| Linux Headless | [meetingsdk-headless-linux-sample](https://github.com/zoom/meetingsdk-headless-linux-sample) | 4 |
| Linux Raw Data | [meetingsdk-linux-raw-recording-sample](https://github.com/zoom/meetingsdk-linux-raw-recording-sample) | 0 |
| Web | [meetingsdk-web-sample](https://github.com/zoom/meetingsdk-web-sample) | 643 |
| Web NPM | [meetingsdk-web](https://github.com/zoom/meetingsdk-web) | 324 |
| React | [meetingsdk-react-sample](https://github.com/zoom/meetingsdk-react-sample) | 177 |
| Auth | [meetingsdk-auth-endpoint-sample](https://github.com/zoom/meetingsdk-auth-endpoint-sample) | 124 |
| Angular | [meetingsdk-angular-sample](https://github.com/zoom/meetingsdk-angular-sample) | 60 |
| Vue.js | [meetingsdk-vuejs-sample](https://github.com/zoom/meetingsdk-vuejs-sample) | 42 |

**Full list**: See [general/references/community-repos.md](../general/references/community-repos.md)

## Resources

- **Official docs**: https://developers.zoom.us/docs/meeting-sdk/
- **Developer forum**: https://devforum.zoom.us/

## Environment Variables

- See [references/environment-variables.md](references/environment-variables.md) for standardized `.env` keys and where to find each value.
