# Meeting SDK Android 5-Minute Preflight Runbook

Use this before deep debugging.

## Skill Doc Standard Note

- Skill entrypoint is `SKILL.md`.
- This runbook is an operational convention (recommended), not a required skill file.
- SDK/API names can drift by version; validate current names against docs/raw-docs before release.

## 1) Confirm Integration Surface

- Confirm this is a Meeting SDK embed path for Android (not REST `join_url` only).
- Choose default/full UI first, then move to custom UI after stable join/start.
- Wrapper platforms (Web/React Native/Electron) require extra runtime and bridge checks.

## 2) Confirm Required Credentials

- Meeting SDK app credentials (Client ID/Secret).
- Backend-generated Meeting SDK signature/JWT.
- Meeting identifiers (`meetingNumber`, password) and ZAK for host start flows when needed.

## 3) Confirm Lifecycle Order

1. Initialize SDK and register event handlers.
2. Authenticate SDK session/token.
3. Join or start meeting/webinar with role-appropriate credentials.
4. Handle in-meeting events and network/media state updates.

## 4) Confirm Event/State Handling

- Correlate meeting/session state changes with participant identity and role.
- Handle reconnect/waiting-room transitions explicitly.
- Keep callback/promise/event handlers idempotent to avoid duplicate actions.

## 5) Confirm Cleanup + Upgrade Posture

- Leave meeting and release SDK resources cleanly.
- Remove listeners/subscriptions during component/app teardown.
- Re-check quarterly version enforcement windows before release updates.

## 6) Quick Probes

- Init/auth succeeds before join/start attempt.
- Join/start flow completes once on target platform without stale state.
- Core media controls (audio/video/share) respond to expected events.

## 7) Fast Decision Tree

- 401/signature errors -> backend signature claims/time skew/app credentials mismatch.
- UI loads but cannot join -> wrong role/ZAK/password field or invalid meeting data.
- Random event behavior -> listeners attached multiple times or detached too early.

## 8) Source Checkpoints

### Official docs

- https://developers.zoom.us/docs/meeting-sdk/android/
- https://marketplacefront.zoom.us/sdk/meeting/android/index.html

### Raw docs in repo

- `raw-docs/developers.zoom.us/docs/meeting-sdk/android/`
- `raw-docs/marketplacefront.zoom.us/sdk/meeting-sdk/android/`
