---
name: zoom-meeting-sdk-android
description: |
  Zoom Meeting SDK for Android native apps. Use when embedding Zoom meetings in Android with
  default/custom UI, PKCE + SDK auth, join/start flows, and Meeting SDK API integration.
user-invocable: false
triggers:
  - "meeting sdk android"
  - "zoom android sdk"
  - "android default ui"
  - "android custom ui"
  - "join meeting android"
  - "start meeting android"
---

# Zoom Meeting SDK (Android)

Use this skill when building Android apps with embedded Zoom meeting capabilities.

## Start Here

1. [android.md](android.md)
2. [concepts/lifecycle-workflow.md](concepts/lifecycle-workflow.md)
3. [concepts/architecture.md](concepts/architecture.md)
4. [examples/join-start-pattern.md](examples/join-start-pattern.md)
5. [scenarios/high-level-scenarios.md](scenarios/high-level-scenarios.md)
6. [references/android-reference-map.md](references/android-reference-map.md)
7. [references/environment-variables.md](references/environment-variables.md)
8. [references/versioning-and-compatibility.md](references/versioning-and-compatibility.md)
9. [troubleshooting/common-issues.md](troubleshooting/common-issues.md)

## Routing Notes

- Use **default UI** first for first successful join/start validation.
- Move to **custom UI** once auth, meeting state transitions, and permissions are stable.
- For signature/JWT mistakes, chain with [../../oauth/SKILL.md](../../oauth/SKILL.md) and [../references/signature-playbook.md](../references/signature-playbook.md).

## Key Sources

- Docs: https://developers.zoom.us/docs/meeting-sdk/android/
- API reference: https://marketplacefront.zoom.us/sdk/meeting/android/index.html
- Broader guide: [../SKILL.md](../SKILL.md)

## Operations

- [RUNBOOK.md](RUNBOOK.md) - 5-minute preflight and debugging checklist.
