# Meeting SDK Android Guide

## Scope

Android Meeting SDK integration for default UI, custom UI, auth, start/join, and in-meeting feature modules.

## Validation Snapshot

- Crawled docs path includes: `get-started`, `integrate`, `start-join-mtg-webinar`, `default-ui`, `custom-ui`, `resource/error-codes`.
- API reference snapshot includes class/interface/function maps from `index.html`, `annotated.html`, `classes.html`, `files.html`, and `functions*` pages.
- Local package checked: `zoom-sdk-android-6.7.5.37500` (contains `mobilertc.aar`, sample apps, dynamic sample modules).

## Practical Guidance

1. Initialize and authenticate SDK.
2. Get first successful join in default UI.
3. Add feature flags/settings and error handling.
4. Move to custom UI only for required UX control.
5. Add observability for meeting status and SDK callback failures.
