# Android Reference Map

## Sources

- Docs: https://developers.zoom.us/docs/meeting-sdk/android/
- API Reference: https://marketplacefront.zoom.us/sdk/meeting/android/index.html

## Crawl Coverage Snapshot

- Docs pages captured: `70`
- API reference pages captured: `1003`

## Key API Entry Pages

- `index.md`
- `annotated.md`
- `classes.md`
- `files.md`
- `hierarchy.md`
- `functions.md` and `functions_*`
- `functions_func_*`
- `functions_vars_*`

## Notable API Surface Areas

- Meeting lifecycle and service controllers
- Audio/video/share controllers
- Breakout room and webinar interfaces
- AI Companion / smart summary interfaces
- Raw data helpers and delegates

## Drift Signals to Watch

- Newly added `AI Companion`, `smart summary`, and `avatar` interfaces.
- Legacy helper names retained with new parallel interfaces.
