# Android High-Level Scenarios

## Scenario 1: Field-service meeting embed

- Technician app embeds meeting in default UI.
- Uses attendee join tokens from backend.
- Adds device telemetry + service-quality diagnostics.

## Scenario 2: Branded healthcare consult

- Start from default UI for reliability.
- Phase in custom UI for constrained controls and guided workflows.
- Enforce strict permission and foreground-service handling.

## Scenario 3: Training/coaching session app

- Uses breakout room and in-meeting chat flows.
- Tracks lifecycle events for attendance and session analytics.
- Uses migration-safe handling for renamed SDK enums across upgrades.
