---
name: zoom-meeting-sdk-electron
description: |
  Zoom Meeting SDK for Electron desktop applications. Use when embedding Zoom meetings in an Electron app
  with the Node addon wrapper, JWT auth, join/start flows, settings controllers, and raw data integration.
user-invocable: false
triggers:
  - electron meeting sdk
  - zoom meeting sdk electron
  - embed zoom in electron
  - electron zoom bot
  - zoom node addon
  - zoom raw data electron
---

# Zoom Meeting SDK (Electron)

Use this skill when building Electron desktop apps that embed Zoom Meeting SDK capabilities through the Electron wrapper.

## Start Here

1. **[Lifecycle Workflow](concepts/lifecycle-workflow.md)** - init -> auth -> join/start -> in-meeting -> cleanup
2. **[SDK Architecture Pattern](concepts/sdk-architecture-pattern.md)** - service/controller/event model in Electron
3. **[Setup Guide](examples/setup-guide.md)** - dependency and build expectations
4. **[Authentication Pattern](examples/authentication-pattern.md)** - SDK JWT generation and auth callbacks
5. **[Join Meeting Pattern](examples/join-meeting-pattern.md)** - start/join meeting execution flow
6. **[SKILL.md](SKILL.md)** - full navigation

## Core Notes

- Electron wrapper is built on top of native Meeting SDK with Node addon bridges.
- Keep SDK key/secret server-side; generate SDK JWT on backend.
- Feature support differs by platform/version; check module docs before implementation.
- Raw data and IPC patterns require explicit security hardening in production.

## References

- [Electron API Reference Index](references/electron-reference.md)
- [Module Map](references/module-map.md)
- [Deprecated and Contradictions](troubleshooting/deprecated-and-contradictions.md)

## Related Skills

- [zoom-meeting-sdk](../SKILL.md)
- [zoom-oauth](../../oauth/SKILL.md)
- [zoom-general](../../general/SKILL.md)


## Merged from meeting-sdk/electron/SKILL.md

# Zoom Meeting SDK Electron - Documentation Index

## Start Here

1. [SKILL.md](SKILL.md)
2. [Lifecycle Workflow](concepts/lifecycle-workflow.md)
3. [SDK Architecture Pattern](concepts/sdk-architecture-pattern.md)
4. [Setup Guide](examples/setup-guide.md)

## Concepts

- [Lifecycle Workflow](concepts/lifecycle-workflow.md)
- [SDK Architecture Pattern](concepts/sdk-architecture-pattern.md)
- [High-Level Scenarios](concepts/high-level-scenarios.md)

## Examples

- [Setup Guide](examples/setup-guide.md)
- [Authentication Pattern](examples/authentication-pattern.md)
- [Join Meeting Pattern](examples/join-meeting-pattern.md)
- [Raw Data Pattern](examples/raw-data-pattern.md)

## References

- [Electron API Reference](references/electron-reference.md)
- [Module Map](references/module-map.md)

## Troubleshooting

- [Common Issues](troubleshooting/common-issues.md)
- [Version Drift](troubleshooting/version-drift.md)
- [Deprecated and Contradictions](troubleshooting/deprecated-and-contradictions.md)

## Operations

- [RUNBOOK.md](RUNBOOK.md) - 5-minute preflight and debugging checklist.
