# High-Level Scenarios

## 1. Desktop internal meeting client

- User signs in to your app.
- Backend mints SDK JWT.
- Electron app embeds join/start for scheduled meetings.
- Controllers handle mute/video/chat/share.

## 2. Compliance-focused recorder assistant

- Controlled join flow for operator accounts.
- Recording and raw data modules capture meeting artifacts.
- Data moves to internal compliance pipeline.

## 3. Support operations dashboard

- Agents join support sessions from desktop app.
- Use participants/chat/share modules for assistance workflows.
- Waiting room and host control automation for queue handling.

## 4. AI-assisted desktop meeting copilot

- Meeting join via Electron SDK.
- Raw data or AI-related modules feed local/remote AI services.
- Live summary/action extraction in side panel.
