# Electron API Reference

Primary crawled references:

- `raw-docs/developers.zoom.us/docs/meeting-sdk/electron.md`
- `raw-docs/developers.zoom.us/docs/meeting-sdk/electron/download-and-install.md`
- `raw-docs/marketplacefront.zoom.us/sdk/meeting-sdk/electron/index.md`

Reference set includes module docs for:

- auth and SDK bootstrap
- meeting service and feature controllers
- settings controllers
- raw data and advanced modules
- generated JS wrapper documentation

Use [Module Map](module-map.md) to navigate quickly by feature area.
