# Meeting SDK iOS 5-Minute Preflight Runbook

Use this before deep debugging.

## Skill Doc Standard Note

- Skill entrypoint is `SKILL.md`.
- This runbook is an operational convention (recommended), not a required skill file.
- SDK/API names can drift by version; validate current names against docs/raw-docs before release.

## 1) Confirm Integration Surface

- Confirm this is a Meeting SDK embed path for iOS (not REST `join_url` only).
- Choose default/full UI first, then move to custom UI after stable join/start.
- Wrapper platforms (Web/React Native/Electron) require extra runtime and bridge checks.

## 2) Confirm Required Credentials

- Meeting SDK app credentials (Client ID/Secret).
- Backend-generated Meeting SDK signature/JWT.
- Meeting identifiers (`meetingNumber`, password) and ZAK for host start flows when needed.

## 3) Confirm Lifecycle Order

1. Initialize SDK and register event handlers.
2. Authenticate SDK session/token.
3. Join or start meeting/webinar with role-appropriate credentials.
4. Handle in-meeting events and network/media state updates.

## 4) Confirm Event/State Handling

- Correlate meeting/session state changes with participant identity and role.
- Handle reconnect/waiting-room transitions explicitly.
- Keep callback/promise/event handlers idempotent to avoid duplicate actions.

## 5) Confirm Cleanup + Upgrade Posture

- Leave meeting and release SDK resources cleanly.
- Remove listeners/subscriptions during component/app teardown.
- Re-check quarterly version enforcement windows before release updates.

## 6) Quick Probes

- Init/auth succeeds before join/start attempt.
- Join/start flow completes once on target platform without stale state.
- Core media controls (audio/video/share) respond to expected events.

## 7) Fast Decision Tree

- 401/signature errors -> backend signature claims/time skew/app credentials mismatch.
- UI loads but cannot join -> wrong role/ZAK/password field or invalid meeting data.
- Random event behavior -> listeners attached multiple times or detached too early.

## 8) Source Checkpoints

### Official docs

- https://developers.zoom.us/docs/meeting-sdk/ios/
- https://marketplacefront.zoom.us/sdk/meeting/ios/annotated.html

### Raw docs in repo

- `raw-docs/developers.zoom.us/docs/meeting-sdk/ios/`
- `raw-docs/marketplacefront.zoom.us/sdk/meeting-sdk/ios/`
