---
name: zoom-meeting-sdk-ios
description: |
  Zoom Meeting SDK for iOS native apps. Use when embedding Zoom meetings in iOS with
  default/custom UI, PKCE + SDK auth, host start with ZAK, and mobile lifecycle handling.
user-invocable: false
triggers:
  - "meeting sdk ios"
  - "zoom ios sdk"
  - "mobilertc ios"
  - "ios default ui"
  - "ios custom ui"
  - "join meeting ios"
  - "start meeting ios"
---

# Zoom Meeting SDK (iOS)

Use this skill when building iOS apps with embedded Zoom meeting capabilities.

## Start Here

1. [ios.md](ios.md)
2. [concepts/lifecycle-workflow.md](concepts/lifecycle-workflow.md)
3. [concepts/architecture.md](concepts/architecture.md)
4. [examples/join-start-pattern.md](examples/join-start-pattern.md)
5. [scenarios/high-level-scenarios.md](scenarios/high-level-scenarios.md)
6. [references/ios-reference-map.md](references/ios-reference-map.md)
7. [references/environment-variables.md](references/environment-variables.md)
8. [references/versioning-and-compatibility.md](references/versioning-and-compatibility.md)
9. [troubleshooting/common-issues.md](troubleshooting/common-issues.md)

## Key Sources

- Docs: https://developers.zoom.us/docs/meeting-sdk/ios/
- API reference: https://marketplacefront.zoom.us/sdk/meeting/ios/annotated.html
- Broader guide: [../SKILL.md](../SKILL.md)

## Operations

- [RUNBOOK.md](RUNBOOK.md) - 5-minute preflight and debugging checklist.
