# iOS Meeting SDK Environment Variables

| Variable | Required | Purpose | Where to find |
| --- | --- | --- | --- |
| `ZOOM_SDK_KEY` | Yes | SDK signing identity | Zoom Marketplace -> Meeting SDK app -> App Credentials |
| `ZOOM_SDK_SECRET` | Yes | Server-side signing secret | Zoom Marketplace -> Meeting SDK app -> App Credentials |
| `ZOOM_MEETING_NUMBER` | Join/start | Meeting identifier | Zoom invite / web portal / Meetings API |
| `ZOOM_MEETING_PASSWORD` | Conditional | Meeting passcode | Zoom invite details / Meetings API |
| `ZOOM_ROLE` | Yes | Signature role (`0` attendee, `1` host) | App business logic |
| `ZOOM_ZAK` | Host start | Host authorization token | Zoom REST API token flow |

## Notes

- Keep secrets server-side only.
- Consider storing only short-lived meeting tokens in app memory.
