# iOS Reference Map

## Sources

- Docs: https://developers.zoom.us/docs/meeting-sdk/ios/
- API Reference: https://marketplacefront.zoom.us/sdk/meeting/ios/annotated.html

## Crawl Coverage Snapshot

- Docs pages captured: `55`
- API reference pages captured: `643`

## Key API Entry Pages

- `annotated.md`
- `classes.md`
- `files.md`
- `hierarchy.md`
- `functions*`
- `globals*`
- `pages.md`

## Notable API Surface Areas

- `MobileRTCMeetingService` category extensions
- Protocol-heavy delegate architecture
- Audio/video/share/raw-data helpers
- BO/webinar/AI companion interfaces

## Drift Signals to Watch

- New AI Companion and smart summary handlers.
- Category-level method movement between releases.
