# iOS High-Level Scenarios

## Scenario 1: Telehealth client app

- Attendee join with strict permission prompts.
- Uses waiting-room and status callbacks for guided UX.
- Records app-level diagnostic events for support triage.

## Scenario 2: Internal host app

- Uses host start flow with `ZAK`.
- Enables moderator tools only after host privilege confirmation.
- Applies policy checks for recording and participant management.

## Scenario 3: Branded custom in-meeting experience

- Starts from default UI parity baseline.
- Adds custom UI modules for selected controls/views.
- Maintains fallback path when advanced features regress after SDK update.
