# Meeting SDK Linux 5-Minute Preflight Runbook

Use this before deep debugging.

## Skill Doc Standard Note

- Skill entrypoint is `SKILL.md`.
- This runbook is an operational convention (recommended), not a required skill file.
- SDK/API names can drift by version; validate current names against docs/raw-docs before release.

## 1) Confirm Integration Surface

- Confirm this is a Meeting SDK embed path for Linux (not REST `join_url` only).
- Choose default/full UI first, then move to custom UI after stable join/start.
- Wrapper platforms (Web/React Native/Electron) require extra runtime and bridge checks.

## 2) Confirm Required Credentials

- Meeting SDK app credentials (Client ID/Secret).
- Backend-generated Meeting SDK signature/JWT.
- Meeting identifiers (`meetingNumber`, password) and ZAK for host start flows when needed.

## 3) Confirm Lifecycle Order

1. Initialize SDK and register event handlers.
2. Authenticate SDK session/token.
3. Join or start meeting/webinar with role-appropriate credentials.
4. Handle in-meeting events and network/media state updates.

## 4) Confirm Event/State Handling

- Correlate meeting/session state changes with participant identity and role.
- Handle reconnect/waiting-room transitions explicitly.
- Keep callback/promise/event handlers idempotent to avoid duplicate actions.

## 5) Confirm Cleanup + Upgrade Posture

- Leave meeting and release SDK resources cleanly.
- Remove listeners/subscriptions during component/app teardown.
- Re-check quarterly version enforcement windows before release updates.

## 6) Quick Probes

- Init/auth succeeds before join/start attempt.
- Join/start flow completes once on target platform without stale state.
- Core media controls (audio/video/share) respond to expected events.

## 7) Fast Decision Tree

- 401/signature errors -> backend signature claims/time skew/app credentials mismatch.
- UI loads but cannot join -> wrong role/ZAK/password field or invalid meeting data.
- Random event behavior -> listeners attached multiple times or detached too early.

## 8) Source Checkpoints

### Official docs

- https://developers.zoom.us/docs/meeting-sdk/linux/
- https://marketplacefront.zoom.us/sdk/meeting/linux/

### Raw docs in repo

- `raw-docs/developers.zoom.us/docs/meeting-sdk/linux/`
- `raw-docs/marketplacefront.zoom.us/sdk/meeting-sdk/linux/`
