# Meeting SDK macOS 5-Minute Preflight Runbook

Use this before deep debugging.

## Skill Doc Standard Note

- Skill entrypoint is `SKILL.md`.
- This runbook is an operational convention (recommended), not a required skill file.
- SDK/API names can drift by version; validate current names against docs/raw-docs before release.

## 1) Confirm Integration Surface

- Confirm this is a Meeting SDK embed path for macOS (not REST `join_url` only).
- Choose default/full UI first, then move to custom UI after stable join/start.
- Wrapper platforms (Web/React Native/Electron) require extra runtime and bridge checks.

## 2) Confirm Required Credentials

- Meeting SDK app credentials (Client ID/Secret).
- Backend-generated Meeting SDK signature/JWT.
- Meeting identifiers (`meetingNumber`, password) and ZAK for host start flows when needed.

## 3) Confirm Lifecycle Order

1. Initialize SDK and register event handlers.
2. Authenticate SDK session/token.
3. Join or start meeting/webinar with role-appropriate credentials.
4. Handle in-meeting events and network/media state updates.

## 4) Confirm Event/State Handling

- Correlate meeting/session state changes with participant identity and role.
- Handle reconnect/waiting-room transitions explicitly.
- Keep callback/promise/event handlers idempotent to avoid duplicate actions.

## 5) Confirm Cleanup + Upgrade Posture

- Leave meeting and release SDK resources cleanly.
- Remove listeners/subscriptions during component/app teardown.
- Re-check quarterly version enforcement windows before release updates.

## 6) Quick Probes

- Init/auth succeeds before join/start attempt.
- Join/start flow completes once on target platform without stale state.
- Core media controls (audio/video/share) respond to expected events.

## 7) Fast Decision Tree

- 401/signature errors -> backend signature claims/time skew/app credentials mismatch.
- UI loads but cannot join -> wrong role/ZAK/password field or invalid meeting data.
- Random event behavior -> listeners attached multiple times or detached too early.

## 8) Source Checkpoints

### Official docs

- https://developers.zoom.us/docs/meeting-sdk/macos/
- https://marketplacefront.zoom.us/sdk/meeting/macos/annotated.html

### Raw docs in repo

- `raw-docs/developers.zoom.us/docs/meeting-sdk/macos/`
- `raw-docs/marketplacefront.zoom.us/sdk/meeting-sdk/macos/`
