---
name: zoom-meeting-sdk-macos
description: |
  Zoom Meeting SDK for macOS native apps. Use when embedding Zoom meetings in macOS with
  default/custom UI, PKCE + SDK auth, host start/join flows, and desktop meeting feature controllers.
user-invocable: false
triggers:
  - "meeting sdk macos"
  - "zoom macos sdk"
  - "mac sdk meeting"
  - "mac custom ui"
  - "mac default ui"
  - "join meeting mac"
  - "start meeting mac"
---

# Zoom Meeting SDK (macOS)

Use this skill when building macOS apps with embedded Zoom meeting capabilities.

## Start Here

1. [macos.md](macos.md)
2. [concepts/lifecycle-workflow.md](concepts/lifecycle-workflow.md)
3. [concepts/architecture.md](concepts/architecture.md)
4. [examples/join-start-pattern.md](examples/join-start-pattern.md)
5. [scenarios/high-level-scenarios.md](scenarios/high-level-scenarios.md)
6. [references/macos-reference-map.md](references/macos-reference-map.md)
7. [references/environment-variables.md](references/environment-variables.md)
8. [references/versioning-and-compatibility.md](references/versioning-and-compatibility.md)
9. [troubleshooting/common-issues.md](troubleshooting/common-issues.md)

## Key Sources

- Docs: https://developers.zoom.us/docs/meeting-sdk/macos/
- API reference: https://marketplacefront.zoom.us/sdk/meeting/macos/annotated.html
- Broader guide: [../SKILL.md](../SKILL.md)

## Operations

- [RUNBOOK.md](RUNBOOK.md) - 5-minute preflight and debugging checklist.
