# Meeting SDK macOS Guide

## Scope

macOS Meeting SDK integration for default/custom UI, auth, join/start, and in-meeting feature controllers.

## Validation Snapshot

- Docs coverage includes: get-started, integrate, start/join/auth paths, default UI, custom UI, service quality, and error-code pages.
- API reference snapshot includes class/protocol maps, globals/functions pages, and file-level references.
- Local package checked: `zoom-sdk-macos-6.7.6.75900` with `ZoomSDKSample` and native macOS app sources.

## Practical Guidance

1. Get stable default UI flow first.
2. Add custom UI and advanced controls incrementally.
3. Validate immersive/share/annotation feature paths after each SDK upgrade.
