# macOS Meeting SDK Environment Variables

| Variable | Required | Purpose | Where to find |
| --- | --- | --- | --- |
| `ZOOM_SDK_KEY` | Yes | SDK signing identity | Zoom Marketplace -> Meeting SDK app -> App Credentials |
| `ZOOM_SDK_SECRET` | Yes | Server-side signing secret | Zoom Marketplace -> Meeting SDK app -> App Credentials |
| `ZOOM_MEETING_NUMBER` | Join/start | Meeting identifier | Zoom invite / web portal / Meetings API |
| `ZOOM_MEETING_PASSWORD` | Conditional | Meeting passcode | Zoom invite details / Meetings API |
| `ZOOM_ROLE` | Yes | Signature role (`0` attendee, `1` host) | App business logic |
| `ZOOM_ZAK` | Host start | Host authorization token | Zoom REST API token flow |

## Notes

- Keep signing on backend.
- For desktop distribution, keep runtime token handling outside checked-in configs.
