# macOS Reference Map

## Sources

- Docs: https://developers.zoom.us/docs/meeting-sdk/macos/
- API Reference: https://marketplacefront.zoom.us/sdk/meeting/macos/annotated.html

## Crawl Coverage Snapshot

- Docs pages captured: `45`
- API reference pages captured: `528`

## Key API Entry Pages

- `annotated.md`
- `classes.md`
- `files.md`
- `hierarchy.md`
- `functions*`
- `globals*`
- `pages.md`

## Notable API Surface Areas

- ZoomSDK service/controller interfaces
- Meeting/audio/video/share/webinar/breakout modules
- AI companion, smart summary, and avatar related interfaces
- Raw data helper/delegate interfaces

## Drift Signals to Watch

- Frequent growth in `globals*` and controller interfaces.
- Added AI Companion and smart-summary-related surfaces across recent versions.
