# macOS High-Level Scenarios

## Scenario 1: Enterprise desktop collaboration app

- Default UI embed for fast rollout.
- Adds policy-based host controls.
- Logs meeting lifecycle and quality stats for support analytics.

## Scenario 2: Media-rich custom meeting app

- Uses custom UI for branded layout and controlled tool access.
- Integrates share/annotation/immersive features.
- Keeps default UI fallback for release safety.

## Scenario 3: Training operations console

- Hosts meetings with role-aware controls.
- Uses breakout and participant controllers.
- Adds upgrade compatibility checks before broad deployment.
