# Meeting SDK React Native 5-Minute Preflight Runbook

Use this before deep debugging.

## Skill Doc Standard Note

- Skill entrypoint is `SKILL.md`.
- This runbook is an operational convention (recommended), not a required skill file.
- SDK/API names can drift by version; validate current names against docs/raw-docs before release.

## 1) Confirm Integration Surface

- Confirm this is a Meeting SDK embed path for React Native (not REST `join_url` only).
- Choose default/full UI first, then move to custom UI after stable join/start.
- Wrapper platforms (Web/React Native/Electron) require extra runtime and bridge checks.

## 2) Confirm Required Credentials

- Meeting SDK app credentials (Client ID/Secret).
- Backend-generated Meeting SDK signature/JWT.
- Meeting identifiers (`meetingNumber`, password) and ZAK for host start flows when needed.

## 3) Confirm Lifecycle Order

1. Initialize SDK and register event handlers.
2. Authenticate SDK session/token.
3. Join or start meeting/webinar with role-appropriate credentials.
4. Handle in-meeting events and network/media state updates.

## 4) Confirm Event/State Handling

- Correlate meeting/session state changes with participant identity and role.
- Handle reconnect/waiting-room transitions explicitly.
- Keep callback/promise/event handlers idempotent to avoid duplicate actions.

## 5) Confirm Cleanup + Upgrade Posture

- Leave meeting and release SDK resources cleanly.
- Remove listeners/subscriptions during component/app teardown.
- Re-check quarterly version enforcement windows before release updates.

## 6) Quick Probes

- Init/auth succeeds before join/start attempt.
- Join/start flow completes once on target platform without stale state.
- Core media controls (audio/video/share) respond to expected events.

## 7) Fast Decision Tree

- 401/signature errors -> backend signature claims/time skew/app credentials mismatch.
- UI loads but cannot join -> wrong role/ZAK/password field or invalid meeting data.
- Random event behavior -> listeners attached multiple times or detached too early.

## 8) Source Checkpoints

### Official docs

- https://developers.zoom.us/docs/meeting-sdk/react-native/
- https://marketplacefront.zoom.us/sdk/meeting/reactnative/modules.html

### Raw docs in repo

- `raw-docs/developers.zoom.us/docs/meeting-sdk/react-native/`
- `raw-docs/marketplacefront.zoom.us/sdk/meeting-sdk/reactnative/`
