---
name: zoom-meeting-sdk-react-native
description: Zoom Meeting SDK for React Native. Use when embedding Zoom meetings in React Native iOS/Android apps with @zoom/meetingsdk-react-native, JWT auth, join/start flows, platform setup, and native bridge troubleshooting.
user-invocable: false
triggers:
  - react native meeting sdk
  - zoom react native
  - meetingsdk-react-native
  - join meeting in react native
  - start meeting with zak
  - zoom mobile sdk wrapper
---

# Zoom Meeting SDK (React Native)

Use this skill when building React Native apps that need embedded Zoom meeting join/start flows.

## Quick Links

1. **[Lifecycle Workflow](concepts/lifecycle-workflow.md)** - init -> auth -> join/start -> in-meeting -> cleanup
2. **[Architecture](concepts/architecture.md)** - JS wrapper, native bridge, iOS/Android SDK layers
3. **[High-Level Scenarios](concepts/high-level-scenarios.md)** - practical product patterns
4. **[Setup Guide](examples/setup-guide.md)** - install package + platform requirements
5. **[Join Meeting Pattern](examples/join-meeting-pattern.md)** - JWT + meetingNumber + password
6. **[Start Meeting Pattern](examples/start-meeting-pattern.md)** - ZAK-based host start
7. **[SKILL.md](SKILL.md)** - full navigation

## Core APIs (Wrapper)

From `@zoom/meetingsdk-react-native` wrapper surface:

- `initSDK(config)`
- `isInitialized()`
- `updateMeetingSetting(config)`
- `joinMeeting(config)`
- `startMeeting(config)`
- `cleanup()`

See: **[Wrapper API](references/wrapper-api.md)**

## Critical Notes

- You still need native iOS/Android Meeting SDK dependencies configured.
- `joinMeeting` and `startMeeting` return numeric status/error codes from native layer.
- For host start flow, pass `zoomAccessToken` (ZAK).
- Keep JWT generation on backend, never embed SDK secret in app.
- Current docs note React Native support up to `0.75.4`; Expo is not supported.

## Platform Guides

- **[iOS Setup](references/ios-setup.md)** - Podfile, optional ReplayKit/app group fields
- **[Android Setup](references/android-setup.md)** - Gradle dependency + options mapping
- **[Native Bridge Notes](references/native-bridge-notes.md)** - behavior differences and gotchas

## Troubleshooting

- **[Common Issues](troubleshooting/common-issues.md)**
- **[Version Drift](troubleshooting/version-drift.md)**
- **[Deprecated/Contradictions](troubleshooting/deprecated-and-contradictions.md)**

## Related Skills

- **[zoom-meeting-sdk](../SKILL.md)** - parent Meeting SDK hub
- **[zoom-oauth](../../oauth/SKILL.md)** - auth flow and token management
- **[zoom-general](../../general/SKILL.md)** - cross-product architecture decisions

## Documentation Index

### Start Here

1. [SKILL.md](SKILL.md)
2. [Lifecycle Workflow](concepts/lifecycle-workflow.md)
3. [Architecture](concepts/architecture.md)
4. [Setup Guide](examples/setup-guide.md)

### Concepts

- [Lifecycle Workflow](concepts/lifecycle-workflow.md)
- [Architecture](concepts/architecture.md)
- [Auth and Token Model](concepts/auth-and-token-model.md)
- [High-Level Scenarios](concepts/high-level-scenarios.md)

### Examples

- [Setup Guide](examples/setup-guide.md)
- [Join Meeting Pattern](examples/join-meeting-pattern.md)
- [Start Meeting Pattern](examples/start-meeting-pattern.md)
- [Provider Hook Pattern](examples/provider-hook-pattern.md)

### References

- [Wrapper API](references/wrapper-api.md)
- [Android Setup](references/android-setup.md)
- [iOS Setup](references/ios-setup.md)
- [Native Bridge Notes](references/native-bridge-notes.md)
- [Official Sources](references/official-sources.md)

### Troubleshooting

- [Common Issues](troubleshooting/common-issues.md)
- [Version Drift](troubleshooting/version-drift.md)
- [Deprecated and Contradictions](troubleshooting/deprecated-and-contradictions.md)

## Operations

- [RUNBOOK.md](RUNBOOK.md) - 5-minute preflight and debugging checklist.
