# Provider Hook Pattern

Use wrapper context consistently.

```tsx
import { ZoomSDKProvider, useZoom } from '@zoom/meetingsdk-react-native';

function MeetingActions() {
  const zoom = useZoom();
  // zoom.joinMeeting / zoom.startMeeting / zoom.cleanup
}
```

Do not call wrapper methods before provider initialization is complete.
