# Start Meeting Pattern

```tsx
import { useZoom } from '@zoom/meetingsdk-react-native';

const zoom = useZoom();

await zoom.startMeeting({
  userName: 'host-name',
  meetingNumber: '123456789',
  zoomAccessToken: '<ZAK>',
});
```

Notes:

- `zoomAccessToken` is required for host start in wrapper validation.
- Missing/expired ZAK returns native start failure code.
