# Official Sources

Primary sources used for this skill:

- Zoom docs (React Native Meeting SDK): https://developers.zoom.us/docs/meeting-sdk/react-native/
- Zoom reference (React Native modules): https://marketplacefront.zoom.us/sdk/meeting/reactnative/modules.html
- Zoom Meeting SDK React Native package 6.7.2 (local archive analysis)
- Crawled docs snapshots under `skills/raw-docs/developers.zoom.us/docs/meeting-sdk/react-native/`
- Crawled reference snapshots under `skills/raw-docs/marketplacefront.zoom.us/sdk/meeting-sdk/reactnative/`

Related:

- Meeting SDK auth: https://developers.zoom.us/docs/meeting-sdk/auth/
- Quickstart repo: https://github.com/zoom/MeetingSDK-ReactNative-Quickstart
