# Meeting SDK (Android) Pointers

This file provides a stable link target for Android Meeting SDK questions.

Start here:
- [../android/SKILL.md](../android/SKILL.md)

## Common Forum Questions

- How do I integrate the SDK with Gradle and resolve dependency conflicts?
- How do I implement custom UI (vs default UI)?
- How do I get audio/video/raw data access?

## Practical Guidance

- Verify you can join a meeting with default UI first.
- Collect logs and the specific error code (many issues are version or parameter mismatches).
- For "Invalid signature" questions: use `signature-playbook.md`.
- Use [../android/references/android-reference-map.md](../android/references/android-reference-map.md) for interface discovery and version drift checks.
