# Meeting SDK (iOS) Pointers

Use this page as a quick starting point for iOS Meeting SDK questions before diving into the deeper iOS references.

Start here:
- [../ios/SKILL.md](../ios/SKILL.md)

## Common Forum Questions

- How do I initialize the iOS Meeting SDK?
- What permissions/entitlements do I need for camera/mic?
- How do I customize UI vs default UI?

## Practical Guidance

- Start with default UI until basic join/start works.
- Confirm camera/mic permission flows.
- When debugging join failures, capture:
  - SDK version
  - init/join return codes
  - meeting number vs meeting UUID confusion
- Use [../ios/references/ios-reference-map.md](../ios/references/ios-reference-map.md) to confirm current API surface before assuming wrapper/sample parity.

## Next

- `android.md` for Android equivalents.
- `authorization.md` and `signature-playbook.md` for auth/signature concepts shared across platforms.
