# Meeting SDK (macOS) Pointers

Stable pointer for macOS Meeting SDK questions.

Start here:
- [../macos/SKILL.md](../macos/SKILL.md)

Common question patterns:
- How do I choose default UI vs custom UI?
- How do I handle start/join flows with host privileges?
- Which service/controller delegates must be registered first?

Practical guidance:
- Validate default UI join path before custom UI.
- Confirm auth/signature and role alignment before host actions.
- Use [../macos/references/macos-reference-map.md](../macos/references/macos-reference-map.md) for API discovery and upgrade drift checks.
