# Meeting SDK Unreal 5-Minute Preflight Runbook

Use this before deep debugging.

## Skill Doc Standard Note

- Skill entrypoint is `SKILL.md`.
- This runbook is an operational convention (recommended), not a required skill file.
- SDK/API names can drift by version; validate current names against docs/raw-docs before release.

## 1) Confirm Integration Surface

- Confirm this is a Meeting SDK embed path for Unreal (not REST `join_url` only).
- Choose default/full UI first, then move to custom UI after stable join/start.
- Wrapper platforms (Web/React Native/Electron) require extra runtime and bridge checks.

## 2) Confirm Required Credentials

- Meeting SDK app credentials (Client ID/Secret).
- Backend-generated Meeting SDK signature/JWT.
- Meeting identifiers (`meetingNumber`, password) and ZAK for host start flows when needed.

## 3) Confirm Lifecycle Order

1. Initialize SDK and register event handlers.
2. Authenticate SDK session/token.
3. Join or start meeting/webinar with role-appropriate credentials.
4. Handle in-meeting events and network/media state updates.

## 4) Confirm Event/State Handling

- Correlate meeting/session state changes with participant identity and role.
- Handle reconnect/waiting-room transitions explicitly.
- Keep callback/promise/event handlers idempotent to avoid duplicate actions.

## 5) Confirm Cleanup + Upgrade Posture

- Leave meeting and release SDK resources cleanly.
- Remove listeners/subscriptions during component/app teardown.
- Re-check quarterly version enforcement windows before release updates.

## 6) Quick Probes

- Init/auth succeeds before join/start attempt.
- Join/start flow completes once on target platform without stale state.
- Core media controls (audio/video/share) respond to expected events.

## 7) Fast Decision Tree

- 401/signature errors -> backend signature claims/time skew/app credentials mismatch.
- UI loads but cannot join -> wrong role/ZAK/password field or invalid meeting data.
- Random event behavior -> listeners attached multiple times or detached too early.

## 8) Source Checkpoints

### Official docs

- https://developers.zoom.us/docs/meeting-sdk/unreal/
- https://marketplacefront.zoom.us/sdk/meeting/unreal/MSDKUnrealSDKreferencedocs.html

### Raw docs in repo

- `raw-docs/developers.zoom.us/docs/meeting-sdk/unreal/`
- `raw-docs/marketplacefront.zoom.us/sdk/meeting-sdk/unreal/`
