---
name: zoom-meeting-sdk-unreal
description: |
  Zoom Meeting SDK for Unreal Engine wrapper integrations. Use when building Unreal projects that
  embed Zoom meetings with C++ and Blueprint wrappers, including wrapper-to-SDK mapping concerns.
user-invocable: false
triggers:
  - "meeting sdk unreal"
  - "zoom unreal sdk"
  - "unreal zoom wrapper"
  - "blueprint zoom sdk"
  - "unreal meeting integration"
---

# Zoom Meeting SDK (Unreal Engine)

Use this skill when integrating Meeting SDK into Unreal Engine projects.

## Start Here

1. [unreal.md](unreal.md)
2. [concepts/lifecycle-workflow.md](concepts/lifecycle-workflow.md)
3. [concepts/architecture.md](concepts/architecture.md)
4. [examples/join-start-pattern.md](examples/join-start-pattern.md)
5. [scenarios/high-level-scenarios.md](scenarios/high-level-scenarios.md)
6. [references/unreal-reference-map.md](references/unreal-reference-map.md)
7. [references/environment-variables.md](references/environment-variables.md)
8. [references/versioning-and-compatibility.md](references/versioning-and-compatibility.md)
9. [troubleshooting/common-issues.md](troubleshooting/common-issues.md)

## Key Sources

- Docs: https://developers.zoom.us/docs/meeting-sdk/unreal/
- API reference: https://marketplacefront.zoom.us/sdk/meeting/unreal/MSDKUnrealSDKreferencedocs.html
- Broader guide: [../SKILL.md](../SKILL.md)

## Operations

- [RUNBOOK.md](RUNBOOK.md) - 5-minute preflight and debugging checklist.
