# Unreal Reference Map

## Sources

- Docs: https://developers.zoom.us/docs/meeting-sdk/unreal/
- API Reference: https://marketplacefront.zoom.us/sdk/meeting/unreal/MSDKUnrealSDKreferencedocs.html

## Crawl Coverage Snapshot

- Docs pages captured: `6`
- API reference pages captured: `1` (single consolidated mapping page)

## Reference Characteristics

- Lists many wrapper interfaces and controllers.
- Explicitly documents method availability across C++ and Blueprint wrappers.
- Notes wrapper modifications/new methods relative to base Meeting SDK behavior.
- Directs developers to Windows SDK reference for unchanged base semantics.

## Drift Signals to Watch

- Wrapper version lag relative to latest native platform SDK versions.
- Changed Blueprint node names/signatures across Unreal wrapper releases.
