# Meeting SDK Web 5-Minute Preflight Runbook

Use this before deep debugging.

## Skill Doc Standard Note

- Skill entrypoint is `SKILL.md`.
- This runbook is an operational convention (recommended), not a required skill file.
- SDK/API names can drift by version; validate current names against docs/raw-docs before release.

## 1) Confirm Integration Surface

- Confirm this is a Meeting SDK embed path for Web (not REST `join_url` only).
- Choose default/full UI first, then move to custom UI after stable join/start.
- Wrapper platforms (Web/React Native/Electron) require extra runtime and bridge checks.

## 2) Confirm Required Credentials

- Meeting SDK app credentials (Client ID/Secret).
- Backend-generated Meeting SDK signature/JWT.
- Meeting identifiers (`meetingNumber`, password) and ZAK for host start flows when needed.

## 3) Confirm Lifecycle Order

1. Initialize SDK and register event handlers.
2. Authenticate SDK session/token.
3. Join or start meeting/webinar with role-appropriate credentials.
4. Handle in-meeting events and network/media state updates.

## 4) Confirm Event/State Handling

- Correlate meeting/session state changes with participant identity and role.
- Handle reconnect/waiting-room transitions explicitly.
- Keep callback/promise/event handlers idempotent to avoid duplicate actions.

## 5) Confirm Cleanup + Upgrade Posture

- Leave meeting and release SDK resources cleanly.
- Remove listeners/subscriptions during component/app teardown.
- Re-check quarterly version enforcement windows before release updates.

## 6) Quick Probes

- Init/auth succeeds before join/start attempt.
- Join/start flow completes once on target platform without stale state.
- Core media controls (audio/video/share) respond to expected events.

## 7) Fast Decision Tree

- 401/signature errors -> backend signature claims/time skew/app credentials mismatch.
- UI loads but cannot join -> wrong role/ZAK/password field or invalid meeting data.
- Random event behavior -> listeners attached multiple times or detached too early.

## 8) Source Checkpoints

### Official docs

- https://developers.zoom.us/docs/meeting-sdk/web/
- https://marketplacefront.zoom.us/sdk/meeting/web/index.html
- https://marketplacefront.zoom.us/sdk/meeting/web/components/index.html

### Raw docs in repo

- `raw-docs/developers.zoom.us/docs/meeting-sdk/web/`
- `raw-docs/marketplacefront.zoom.us/sdk/meeting-sdk/web/client-view/`
- `raw-docs/marketplacefront.zoom.us/sdk/meeting-sdk/web/component-view/`
