# Meeting SDK Web Client View 5-Minute Preflight Runbook

Use this before deep debugging.

## Skill Doc Standard Note

- Skill entrypoint is `SKILL.md`.
- This runbook is an operational convention (recommended), not a required skill file.
- SDK/API names can drift by version; validate current names against docs/raw-docs before release.

## 1) Confirm Integration Surface

- Confirm this is a Meeting SDK embed path for Web Client View (not REST `join_url` only).
- Choose default/full UI first, then move to custom UI after stable join/start.
- Wrapper platforms (Web/React Native/Electron) require extra runtime and bridge checks.

## 2) Confirm Required Credentials

- Meeting SDK app credentials (Client ID/Secret).
- Backend-generated Meeting SDK signature/JWT.
- Meeting identifiers (`meetingNumber`, password) and ZAK for host start flows when needed.

## 3) Confirm Lifecycle Order

1. Initialize SDK and register event handlers.
2. Authenticate SDK session/token.
3. Join or start meeting/webinar with role-appropriate credentials.
4. Handle in-meeting events and network/media state updates.

## 4) Confirm Event/State Handling

- Correlate meeting/session state changes with participant identity and role.
- Handle reconnect/waiting-room transitions explicitly.
- Keep callback/promise/event handlers idempotent to avoid duplicate actions.

## 5) Confirm Cleanup + Upgrade Posture

- Leave meeting and release SDK resources cleanly.
- Remove listeners/subscriptions during component/app teardown.
- Re-check quarterly version enforcement windows before release updates.

## 6) Quick Probes

- Init/auth succeeds before join/start attempt.
- Join/start flow completes once on target platform without stale state.
- Core media controls (audio/video/share) respond to expected events.

## 7) Fast Decision Tree

- 401/signature errors -> backend signature claims/time skew/app credentials mismatch.
- UI loads but cannot join -> wrong role/ZAK/password field or invalid meeting data.
- Random event behavior -> listeners attached multiple times or detached too early.

## 8) Source Checkpoints

### Official docs

- https://developers.zoom.us/docs/meeting-sdk/web/
- https://marketplacefront.zoom.us/sdk/meeting/web/index.html

### Raw docs in repo

- `raw-docs/developers.zoom.us/docs/meeting-sdk/web/client-view/`
- `raw-docs/marketplacefront.zoom.us/sdk/meeting-sdk/web/client-view/`
