# Client View Reference Index

Use this index when you need the stable entrypoints around Client View behavior before deeper per-method pages are expanded.

- [Client View Skill](../SKILL.md)
- [SharedArrayBuffer Setup](../../concepts/sharedarraybuffer.md)
- [Error Codes](../../troubleshooting/error-codes.md)
- [Common Issues](../../troubleshooting/common-issues.md)
- [Official API Reference](https://marketplacefront.zoom.us/sdk/meeting/web/index.html)
