# Component View Reference Index

Use this index when you need the stable entrypoints around Component View behavior before deeper per-method pages are expanded.

- [Component View Skill](../SKILL.md)
- [SharedArrayBuffer Setup](../../concepts/sharedarraybuffer.md)
- [Error Codes](../../troubleshooting/error-codes.md)
- [Common Issues](../../troubleshooting/common-issues.md)
- [Official API Reference](https://marketplacefront.zoom.us/sdk/meeting/web/components/index.html)
