# Client View (Basic) Example

Minimal "get it to join" shape for Client View. Use it when you want the smallest possible starting point before layering in more configuration.

## When To Use

- You want the classic Zoom Web Client look.
- You are OK with callback-style APIs and less UI customization.

## Next

- Read `../client-view/SKILL.md` for the full integration and config knobs.
