# Component View (React) Example

Minimal "get it to join" shape for Component View in a React app. Use it as a starting point before adding more layout, state, and event handling.

## When To Use

- You want an embeddable meeting experience inside your UI.
- You want Promise-based APIs and more layout control.

## Next

- Read `../component-view/SKILL.md` for the full integration and event patterns.
