# Meeting SDK Windows 5-Minute Preflight Runbook

Use this before deep debugging.

## Skill Doc Standard Note

- Skill entrypoint is `SKILL.md`.
- This runbook is an operational convention (recommended), not a required skill file.
- SDK/API names can drift by version; validate current names against docs/raw-docs before release.

## 1) Confirm Integration Surface

- Confirm this is a Meeting SDK embed path for Windows (not REST `join_url` only).
- Choose default/full UI first, then move to custom UI after stable join/start.
- Wrapper platforms (Web/React Native/Electron) require extra runtime and bridge checks.

## 2) Confirm Required Credentials

- Meeting SDK app credentials (Client ID/Secret).
- Backend-generated Meeting SDK signature/JWT.
- Meeting identifiers (`meetingNumber`, password) and ZAK for host start flows when needed.

## 3) Confirm Lifecycle Order

1. Initialize SDK and register event handlers.
2. Authenticate SDK session/token.
3. Join or start meeting/webinar with role-appropriate credentials.
4. Handle in-meeting events and network/media state updates.

## 4) Confirm Event/State Handling

- Correlate meeting/session state changes with participant identity and role.
- Handle reconnect/waiting-room transitions explicitly.
- Keep callback/promise/event handlers idempotent to avoid duplicate actions.

## 5) Confirm Cleanup + Upgrade Posture

- Leave meeting and release SDK resources cleanly.
- Remove listeners/subscriptions during component/app teardown.
- Re-check quarterly version enforcement windows before release updates.

## 6) Quick Probes

- Init/auth succeeds before join/start attempt.
- Join/start flow completes once on target platform without stale state.
- Core media controls (audio/video/share) respond to expected events.

## 7) Fast Decision Tree

- 401/signature errors -> backend signature claims/time skew/app credentials mismatch.
- UI loads but cannot join -> wrong role/ZAK/password field or invalid meeting data.
- Random event behavior -> listeners attached multiple times or detached too early.

## 8) Source Checkpoints

### Official docs

- https://developers.zoom.us/docs/meeting-sdk/windows/
- https://marketplacefront.zoom.us/sdk/meeting/windows/annotated.html

### Raw docs in repo

- `raw-docs/developers.zoom.us/docs/meeting-sdk/windows/`
- `raw-docs/marketplacefront.zoom.us/sdk/meeting-sdk/windows/`
