# Device Flow

See [../concepts/oauth-flows.md](../concepts/oauth-flows.md) and official Zoom samples for implementation details.

Official sample repositories:
- https://github.com/zoom/oauth-sample-app
- https://github.com/zoom/server-to-server-oauth-token
- https://github.com/zoom/server-to-server-oauth-starter-api
- https://github.com/zoom/user-level-oauth-starter
