# Pkce Implementation

See [../concepts/oauth-flows.md](../concepts/oauth-flows.md) and official Zoom samples for implementation details.

Official sample repositories:
- https://github.com/zoom/oauth-sample-app
- https://github.com/zoom/server-to-server-oauth-token
- https://github.com/zoom/server-to-server-oauth-starter-api
- https://github.com/zoom/user-level-oauth-starter
