# S2s Oauth Basic

See [../concepts/oauth-flows.md](../concepts/oauth-flows.md) and official Zoom samples for implementation details.

Official sample repositories:
- https://github.com/zoom/oauth-sample-app
- https://github.com/zoom/server-to-server-oauth-token
- https://github.com/zoom/server-to-server-oauth-starter-api
- https://github.com/zoom/user-level-oauth-starter
