# Token Refresh

See [../concepts/oauth-flows.md](../concepts/oauth-flows.md) and official Zoom samples for implementation details.

Official sample repositories:
- https://github.com/zoom/oauth-sample-app
- https://github.com/zoom/server-to-server-oauth-token
- https://github.com/zoom/server-to-server-oauth-starter-api
- https://github.com/zoom/user-level-oauth-starter
