# User Oauth Basic

See [../concepts/oauth-flows.md](../concepts/oauth-flows.md) and official Zoom samples for implementation details.

Official sample repositories:
- https://github.com/zoom/oauth-sample-app
- https://github.com/zoom/server-to-server-oauth-token
- https://github.com/zoom/server-to-server-oauth-starter-api
- https://github.com/zoom/user-level-oauth-starter
