# User Oauth Mysql

See [../concepts/oauth-flows.md](../concepts/oauth-flows.md) and official Zoom samples for implementation details.

Official sample repositories:
- https://github.com/zoom/oauth-sample-app
- https://github.com/zoom/server-to-server-oauth-token
- https://github.com/zoom/server-to-server-oauth-starter-api
- https://github.com/zoom/user-level-oauth-starter
