# Redirect Uri Issues

See [../references/oauth-errors.md](../references/oauth-errors.md) for complete error reference.

Common OAuth error codes: 4700-4741

For specific error details, consult the error reference documentation.
