# Scope Issues

See [../references/oauth-errors.md](../references/oauth-errors.md) for complete error reference.

Common OAuth error codes: 4700-4741

For specific error details, consult the error reference documentation.
