# Zoom Probe SDK (Overview)

Probe SDK is a web diagnostics SDK used to validate media devices, network quality, and browser capability before meeting/session workflows.

For full documentation and navigation, start at [SKILL.md](SKILL.md).

## Quick Links

- [Architecture and Lifecycle](concepts/architecture-and-lifecycle.md)
- [High-Level Scenarios](scenarios/high-level-scenarios.md)
- [Diagnostic Page Pattern](examples/diagnostic-page-pattern.md)
- [Comprehensive Network Pattern](examples/comprehensive-network-pattern.md)
- [Probe Reference Map](references/probe-reference-map.md)
- [Sample Validation](references/samples-validation.md)
- [Common Issues](troubleshooting/common-issues.md)
