# User Management (Create/List/Update)

This doc targets the common "how do I list users / create users / search users" forum clusters.

## Common Tasks

- List users with pagination
- Create user (custCreate / SSO users vary by account settings)
- Update user type/license
- Deactivate/delete users

## Pitfalls

- Page size vs plan limits.
- Admin-only scopes needed for many user operations.
- "Search by first name" is not always supported as a direct filter; you may need to page and filter client-side.

