# Rivet Source Map

## Crawled Docs (local raw-docs)

- `tools/zoom-crawler/raw-docs/developers.zoom.us/docs/rivet/javascript.md`
- `tools/zoom-crawler/raw-docs/developers.zoom.us/docs/rivet/javascript/get-started.md`
- `tools/zoom-crawler/raw-docs/developers.zoom.us/docs/rivet/javascript/authorization.md`
- `tools/zoom-crawler/raw-docs/developers.zoom.us/docs/rivet/javascript/apis-events.md`
- `tools/zoom-crawler/raw-docs/developers.zoom.us/docs/rivet/javascript/config-options.md`
- `tools/zoom-crawler/raw-docs/developers.zoom.us/docs/rivet/javascript/deployment.md`
- `tools/zoom-crawler/raw-docs/developers.zoom.us/docs/rivet/javascript/event-shortcuts.md`
- `tools/zoom-crawler/raw-docs/zoom.github.io/rivet-javascript/` (TypeDoc crawl)

## External Validation Repos

- `zoom/rivet-javascript-sample`
- `zoom/isv-rivet-starter`
- `zoom/Rivet-Server-Sample`
- `zoom/rivet-javascript`
