# Zoom Rivet SDK (Overview)

Rivet is a server-side framework for Zoom integrations in JavaScript/TypeScript.

For full documentation and navigation, start at [SKILL.md](SKILL.md).

## Quick Links

- [Architecture and Lifecycle](concepts/architecture-and-lifecycle.md)
- [High-Level Scenarios](scenarios/high-level-scenarios.md)
- [Getting Started Pattern](examples/getting-started-pattern.md)
- [Multi-Client Pattern](examples/multi-client-pattern.md)
- [Reference Map](references/rivet-reference-map.md)
- [Sample Validation](references/samples-validation.md)
- [Common Issues](troubleshooting/common-issues.md)
