# Manual WebSocket Implementation

Full RTMS protocol implementation without the SDK. Use this for:
- Languages without SDK support
- Custom protocol requirements
- Learning the underlying protocol

## Overview

RTMS requires two WebSocket connections:
1. **Signaling WebSocket** - Control plane (handshake, heartbeat, start/stop)
2. **Media WebSocket** - Data plane (audio, video, transcript, chat, share)

## Complete Implementation

```javascript
const WebSocket = require('ws');
const crypto = require('crypto');
const express = require('express');

const app = express();
app.use(express.json());

// Configuration
const CLIENT_ID = process.env.ZOOM_CLIENT_ID;
const CLIENT_SECRET = process.env.ZOOM_CLIENT_SECRET;
const SECRET_TOKEN = process.env.ZOOM_SECRET_TOKEN;

// Active connections
const signalingConnections = new Map();
const mediaConnections = new Map();
const activeSessions = new Map();
const activeVideoUsers = new Map();

// ============================================
// SIGNATURE GENERATION
// Uses meeting_uuid for meetings/webinars, session_id for Video SDK
// ============================================

function generateSignature(clientId, idValue, streamId, clientSecret) {
  const message = `${clientId},${idValue},${streamId}`;
  return crypto.createHmac('sha256', clientSecret)
    .update(message)
    .digest('hex');
}

// ============================================
// WEBHOOK HANDLER
// ============================================

const RTMS_EVENTS = ['meeting.rtms_started', 'webinar.rtms_started', 'session.rtms_started'];
const RTMS_STOP_EVENTS = ['meeting.rtms_stopped', 'webinar.rtms_stopped', 'session.rtms_stopped'];

app.post('/webhook', (req, res) => {
  // CRITICAL: Respond 200 IMMEDIATELY before any processing!
  res.status(200).send();
  
  const { event, payload } = req.body;
  
  // Handle URL validation challenge
  if (event === 'endpoint.url_validation') {
    const hash = crypto
      .createHmac('sha256', SECRET_TOKEN)
      .update(payload.plainToken)
      .digest('hex');
    return res.json({ 
      plainToken: payload.plainToken, 
      encryptedToken: hash 
    });
  }
  
  // Handle RTMS events (meetings, webinars, and Video SDK)
  if (RTMS_EVENTS.includes(event)) {
    handleRTMSStarted(payload.object);
  } else if (RTMS_STOP_EVENTS.includes(event)) {
    handleRTMSStopped(payload.object);
  }
});

// ============================================
// RTMS START HANDLER
// ============================================

function handleRTMSStarted(payload) {
  const { rtms_stream_id, server_urls } = payload;
  // meeting_uuid for meetings/webinars, session_id for Video SDK
  const idValue = payload.meeting_uuid || payload.session_id;
  
  // Prevent duplicate connections
  if (activeSessions.has(rtms_stream_id)) {
    console.log('Already connected to this stream, ignoring');
    return;
  }
  
  activeSessions.set(rtms_stream_id, {
    idValue: idValue,
    startTime: Date.now()
  });
  
  connectToSignaling(idValue, rtms_stream_id, server_urls);
}

// ============================================
// SIGNALING WEBSOCKET
// ============================================

function connectToSignaling(idValue, streamId, serverUrl) {
  console.log('Connecting to signaling:', serverUrl);
  
  const signature = generateSignature(CLIENT_ID, idValue, streamId, CLIENT_SECRET);
  const ws = new WebSocket(serverUrl);
  
  signalingConnections.set(streamId, ws);
  
  ws.on('open', () => {
    console.log('Signaling connected, sending handshake');
    
    ws.send(JSON.stringify({
      msg_type: 1,                    // SIGNALING_HAND_SHAKE_REQ
      protocol_version: 1,
      meeting_uuid: idValue,          // Works for both meeting_uuid and session_id
      rtms_stream_id: streamId,
      sequence: Math.floor(Math.random() * 1000000),
      signature: signature,
      media_type: 9                   // AUDIO(1) | TRANSCRIPT(8)
    }));
  });
  
  ws.on('message', (data) => {
    const msg = JSON.parse(data.toString());
    handleSignalingMessage(msg, idValue, streamId);
  });
  
  ws.on('close', (code, reason) => {
    console.log('Signaling closed:', code, reason.toString());
    signalingConnections.delete(streamId);
    // Implement reconnection logic if needed
  });
  
  ws.on('error', (error) => {
    console.error('Signaling error:', error);
  });
}

function handleSignalingMessage(msg, idValue, streamId) {
  switch (msg.msg_type) {
    case 2:  // SIGNALING_HAND_SHAKE_RESP
      if (msg.status_code === 0) {
        console.log('Signaling handshake success');
        
        // Extract media server URL and connect
        const mediaUrl = msg.media_server.server_urls.all;
        connectToMedia(idValue, streamId, mediaUrl);
      } else {
        console.error('Signaling handshake failed:', msg.status_code);
      }
      break;
      
    case 6:  // EVENT_UPDATE
      handleEventUpdate(msg, streamId);
      break;
      
    case 8:  // STREAM_STATE_UPDATE
      console.log('Stream state:', msg.state);
      break;
      
    case 9:  // SESSION_STATE_UPDATE
      console.log('Session state:', msg.state);
      break;
      
    case 12:  // KEEP_ALIVE_REQ
      const signalingWs = signalingConnections.get(streamId);
      if (signalingWs) {
        signalingWs.send(JSON.stringify({
          msg_type: 13,               // KEEP_ALIVE_RESP
          timestamp: msg.timestamp
        }));
      }
      break;
  }
}

function handleEventUpdate(msg, streamId) {
  const eventType = msg.event?.event_type ?? msg.event_type;
  const participants = msg.event?.participants ?? [];

  switch (eventType) {
    case 2:  // ACTIVE_SPEAKER_CHANGE
      console.log('Active speaker:', msg.user_name);
      break;
    case 3:  // PARTICIPANT_JOIN
      console.log('Participant joined:', msg.user_name);
      break;
    case 4:  // PARTICIPANT_LEAVE
      console.log('Participant left:', msg.user_name);
      break;
    case 5:  // SHARING_START
      console.log('Sharing started by:', msg.user_name);
      break;
    case 6:  // SHARING_STOP
      console.log('Sharing stopped');
      break;
    case 8:  // PARTICIPANT_VIDEO_ON
      for (const participant of participants) {
        const set = activeVideoUsers.get(streamId) || new Set();
        set.add(participant.user_id);
        activeVideoUsers.set(streamId, set);
      }
      break;
    case 9:  // PARTICIPANT_VIDEO_OFF
      for (const participant of participants) {
        activeVideoUsers.get(streamId)?.delete(participant.user_id);
      }
      break;
  }
}

// ============================================
// MEDIA WEBSOCKET
// ============================================

function connectToMedia(idValue, streamId, mediaUrl) {
  console.log('Connecting to media:', mediaUrl);
  
  const signature = generateSignature(CLIENT_ID, idValue, streamId, CLIENT_SECRET);
  const ws = new WebSocket(mediaUrl);
  
  mediaConnections.set(streamId, ws);
  
  ws.on('open', () => {
    console.log('Media connected, sending handshake');
    
    ws.send(JSON.stringify({
      msg_type: 3,                    // DATA_HAND_SHAKE_REQ
      protocol_version: 1,
      meeting_uuid: idValue,          // Works for both meeting_uuid and session_id
      rtms_stream_id: streamId,
      signature: signature,
      media_type: 9,                  // AUDIO(1) | TRANSCRIPT(8)
      payload_encryption: false,
      media_params: {
        audio: {
          content_type: 2,            // RAW_AUDIO
          sample_rate: 1,             // 16kHz
          channel: 1,                 // Mono
          codec: 1,                   // L16 (PCM)
          data_opt: 1,                // Mixed stream
          send_rate: 20               // 20ms chunks
        },
        transcript: {
          content_type: 5,            // TEXT
          src_language: 9,            // English
          enable_lid: false           // Fixed language, no auto-switch
        }
      }
    }));
  });
  
  ws.on('message', (data) => {
    const msg = JSON.parse(data.toString());
    handleMediaMessage(msg, streamId);
  });
  
  ws.on('close', (code, reason) => {
    console.log('Media closed:', code, reason.toString());
    mediaConnections.delete(streamId);
  });
  
  ws.on('error', (error) => {
    console.error('Media error:', error);
  });
}

function handleMediaMessage(msg, streamId) {
  switch (msg.msg_type) {
    case 4:  // DATA_HAND_SHAKE_RESP
      if (msg.status_code === 0) {
        console.log('Media handshake success, sending client ready');
        
        // Tell signaling we're ready to receive
        const signalingWs = signalingConnections.get(streamId);
        if (signalingWs) {
          signalingWs.send(JSON.stringify({
            msg_type: 7,              // CLIENT_READY_ACK
            rtms_stream_id: streamId
          }));
        }
      } else {
        console.error('Media handshake failed:', msg.status_code);
      }
      break;
      
    case 12:  // KEEP_ALIVE_REQ
      const mediaWs = mediaConnections.get(streamId);
      if (mediaWs) {
        mediaWs.send(JSON.stringify({
          msg_type: 13,               // KEEP_ALIVE_RESP
          timestamp: msg.timestamp
        }));
      }
      break;
      
    case 14:  // MEDIA_DATA_AUDIO
      handleAudioData(msg);
      break;
      
    case 15:  // MEDIA_DATA_VIDEO
      handleVideoData(msg);
      break;
      
    case 16:  // MEDIA_DATA_SHARE
      handleShareData(msg);
      break;
      
    case 17:  // MEDIA_DATA_TRANSCRIPT
      handleTranscriptData(msg);
      break;
      
    case 18:  // MEDIA_DATA_CHAT
      handleChatData(msg);
      break;
  }
}

// ============================================
// MEDIA DATA HANDLERS
// ============================================

function handleAudioData(msg) {
  const audioBuffer = Buffer.from(msg.content, 'base64');
  console.log(`Audio: ${audioBuffer.length} bytes from ${msg.user_name || 'mixed'}`);
  
  // Process audio:
  // - Send to transcription service
  // - Save to file
  // - Stream to output
}

function handleVideoData(msg) {
  const videoBuffer = Buffer.from(msg.content, 'base64');
  console.log(`Video: ${videoBuffer.length} bytes from ${msg.user_name}`);
  
  // Process video:
  // - Decode H.264/JPG
  // - Save frames
  // - AI analysis
}

function handleShareData(msg) {
  const shareBuffer = Buffer.from(msg.content, 'base64');
  console.log(`Share: ${shareBuffer.length} bytes from ${msg.user_name}`);
}

function handleTranscriptData(msg) {
  console.log(`[${msg.user_name}]: ${msg.content}`);
  
  // Save transcript, process with AI, etc.
}

function handleChatData(msg) {
  console.log(`[Chat] ${msg.user_name}: ${msg.content}`);
}

// ============================================
// RTMS STOP HANDLER
// ============================================

function handleRTMSStopped(payload) {
  const streamId = payload.rtms_stream_id;
  
  console.log('RTMS stopped:', streamId);
  
  // Close connections
  const signalingWs = signalingConnections.get(streamId);
  const mediaWs = mediaConnections.get(streamId);
  
  if (signalingWs) signalingWs.close();
  if (mediaWs) mediaWs.close();
  
  // Cleanup
  signalingConnections.delete(streamId);
  mediaConnections.delete(streamId);
  activeSessions.delete(streamId);
}

// ============================================
// START SERVER
// ============================================

const PORT = process.env.PORT || 3000;
app.listen(PORT, () => {
  console.log(`RTMS server running on port ${PORT}`);
});
```

## Message Type Reference

### Signaling Messages

| msg_type | Name | Direction | Description |
|----------|------|-----------|-------------|
| 1 | SIGNALING_HAND_SHAKE_REQ | Client -> Server | Initial handshake |
| 2 | SIGNALING_HAND_SHAKE_RESP | Server -> Client | Handshake response with media URL |
| 5 | EVENT_SUBSCRIPTION | Client -> Server | Subscribe to events |
| 6 | EVENT_UPDATE | Server -> Client | Event notification |
| 7 | CLIENT_READY_ACK | Client -> Server | Ready to receive media |
| 8 | STREAM_STATE_UPDATE | Server -> Client | Stream state changed |
| 9 | SESSION_STATE_UPDATE | Server -> Client | Session state changed |
| 12 | KEEP_ALIVE_REQ | Server -> Client | Heartbeat ping |
| 13 | KEEP_ALIVE_RESP | Client -> Server | Heartbeat pong |

### Media Messages

| msg_type | Name | Direction | Description |
|----------|------|-----------|-------------|
| 3 | DATA_HAND_SHAKE_REQ | Client -> Server | Media handshake with params |
| 4 | DATA_HAND_SHAKE_RESP | Server -> Client | Media handshake response |
| 12 | KEEP_ALIVE_REQ | Server -> Client | Heartbeat ping |
| 13 | KEEP_ALIVE_RESP | Client -> Server | Heartbeat pong |
| 14 | MEDIA_DATA_AUDIO | Server -> Client | Audio data |
| 15 | MEDIA_DATA_VIDEO | Server -> Client | Video data |
| 16 | MEDIA_DATA_SHARE | Server -> Client | Screen share data |
| 17 | MEDIA_DATA_TRANSCRIPT | Server -> Client | Transcript data |
| 18 | MEDIA_DATA_CHAT | Server -> Client | Chat message |

## Media Parameters

### Audio Parameters

```javascript
{
  content_type: 2,     // 1=RTP, 2=RAW_AUDIO
  sample_rate: 1,      // 0=8kHz, 1=16kHz, 2=32kHz, 3=48kHz
  channel: 1,          // 1=Mono, 2=Stereo (OPUS only)
  codec: 1,            // 1=L16, 2=G.711, 3=G.722, 4=OPUS
  data_opt: 1,         // 1=Mixed, 2=Multi-streams
  send_rate: 20        // Chunk size in ms (multiple of 20)
}

function subscribeToParticipantVideo(streamId, userId) {
  const signalingWs = signalingConnections.get(streamId);
  if (!signalingWs) return;

  signalingWs.send(JSON.stringify({
    msg_type: 28, // VIDEO_SUBSCRIPTION_REQ
    user_id: userId,
    subscribe: true,
    timestamp: Date.now()
  }));
}

function closeStream(streamId) {
  const signalingWs = signalingConnections.get(streamId);
  if (!signalingWs) return;

  signalingWs.send(JSON.stringify({
    msg_type: 21, // STREAM_CLOSE_REQ
    rtms_stream_id: streamId
  }));
}
```

## March 2026 Notes

- The new `PARTICIPANT_VIDEO_ON` / `PARTICIPANT_VIDEO_OFF` events tell you which participants currently have subscribable camera streams.
- To receive one participant camera feed, use `VIDEO_SINGLE_INDIVIDUAL_STREAM` in the video media handshake and then send `VIDEO_SUBSCRIPTION_REQ`.
- RTMS currently supports only **one** individual participant video stream at a time. A new subscription replaces the previous one.
- `STREAM_CLOSE_REQ` / `STREAM_CLOSE_RESP` let the backend terminate a stream cleanly.
- Exact numeric values:
  - `PARTICIPANT_VIDEO_ON = 8`
  - `PARTICIPANT_VIDEO_OFF = 9`
  - `STREAM_CLOSE_REQ = 21`
  - `STREAM_CLOSE_RESP = 22`
  - `VIDEO_SUBSCRIPTION_REQ = 28`
  - `VIDEO_SUBSCRIPTION_RESP = 29`

### Video Parameters

```javascript
{
  content_type: 3,     // 3=RAW_VIDEO
  codec: 7,            // 5=JPG, 6=PNG, 7=H.264
  resolution: 2,       // 1=SD, 2=HD, 3=FHD, 4=QHD
  fps: 25,             // 1-30 (JPG/PNG max 5)
  data_opt: 3          // 3=Single active speaker
}
```

### Screen Share Parameters

```javascript
{
  content_type: 3,     // 3=RAW_VIDEO
  codec: 5,            // 5=JPG, 6=PNG, 7=H.264
  resolution: 3,       // 1=SD, 2=HD, 3=FHD, 4=QHD
  fps: 1               // 1-30 (JPG/PNG max 1)
}
```

### Transcript Parameters

```javascript
{
  content_type: 5,     // 5=TEXT
  src_language: 9,     // 9=English
  enable_lid: false    // Fixed language, no auto-switch
}
```

## Status Codes

| Code | Name | Description |
|------|------|-------------|
| 0 | STATUS_OK | Success |
| 3 | STATUS_INVALID_SIGNATURE | Invalid signature |
| 8 | STATUS_DUPLICATE_SIGNAL_REQUEST | Duplicate signaling connection |
| 16 | STATUS_DUPLICATE_MEDIA_DATA_CONNECTION | Duplicate media connection |
| 40 | STATUS_INVALID_RTMS_SESSION_ID | Invalid RTMS session ID |
| 43 | STATUS_INVALID_MEDIA_TRANSCRIPT_SROUCE_LANGUAGE | Invalid transcript source language |

See [Data Types](../references/data-types.md) for complete list.

## Error Handling

```javascript
// Implement exponential backoff for reconnection
let retryDelay = 1000;

ws.on('close', (code, reason) => {
  console.log('Connection closed:', code, reason);
  
  // Don't reconnect if intentionally closed
  if (code === 1000) return;
  
  setTimeout(() => {
    reconnect();
  }, retryDelay);
  
  retryDelay = Math.min(retryDelay * 2, 30000);
});

ws.on('error', (error) => {
  console.error('WebSocket error:', error);
  // Connection will close, triggering reconnection
});
```

## Gap-Filled Audio Recording

Fill gaps with silence for continuous playback:

```javascript
function handleAudioData(msg, streamId) {
  const now = msg.timestamp;
  const last = lastTimestamps.get(streamId) || now;
  const gap = now - last;
  
  // Fill gaps >= 500ms with silence
  if (gap >= 500) {
    const silentFrames = Math.floor(gap / 20);
    console.log(`Filling ${silentFrames} silent frames`);
    
    for (let i = 0; i < silentFrames; i++) {
      const silentFrame = Buffer.alloc(640); // 20ms @ 16kHz mono
      writeToFile(silentFrame);
    }
  }
  
  lastTimestamps.set(streamId, now);
  
  const audioBuffer = Buffer.from(msg.content, 'base64');
  writeToFile(audioBuffer);
}
```

## Next Steps

- **[SDK Quickstart](sdk-quickstart.md)** - SDK handles all this complexity
- **[AI Integration](ai-integration.md)** - Transcription and analysis
- **[Data Types](../references/data-types.md)** - All enums and constants
