# Dropdown Selects (Chatbot API)

Dropdowns can be used for:

- picking a channel
- selecting a user
- selecting from a fixed list

## Pattern

1. Send a card with a select/dropdown element.
2. User selects an option and submits (or triggers an action).
3. Handle selection via webhook and update state.

