# JID Formats (Quick Guide)

JIDs identify users/bots in Team Chat contexts.

## Practical Tips

- Treat JIDs as opaque identifiers.
- Store them exactly as received.
- Don’t parse structure unless Zoom explicitly documents the format you need.

