# Scopes Reference (Common)

## Team Chat API

Common scopes include:

- `chat_message:write`
- `chat_channel:read`

## Chatbot API

The Chatbot feature uses bot credentials; typical setup includes enabling the feature and using the bot token.

## Pitfall

After adding scopes in Marketplace, users often need to reauthorize to grant them.

