# Video SDK Android 5-Minute Preflight Runbook

Use this before deep debugging.

## Skill Doc Standard Note

- Skill entrypoint is `SKILL.md`.
- This runbook is an operational convention (recommended), not a required skill file.
- SDK/API names can drift by version; validate current names against docs/raw-docs before release.

## 1) Confirm Integration Surface

- Confirm this is a Video SDK custom session flow for Android (not Meeting SDK).
- Verify UI/state are driven by session events, not meeting semantics.
- Wrapper platforms require JS/native bridge synchronization checks.

## 2) Confirm Required Credentials

- Video SDK app credentials (SDK Key/Secret) stored server-side.
- Backend-generated session JWT token.
- Session fields (`sessionName`, `userName`, role type) resolved before join.

## 3) Confirm Lifecycle Order

1. Initialize SDK client/context and register event listeners.
2. Generate/fetch session token from backend.
3. Join session and establish media streams.
4. Handle participant/media/control events during active session.

## 4) Confirm Event/State Handling

- Keep participant state keyed by user/session IDs.
- Reconcile subscribe/unsubscribe transitions for video/audio/share streams.
- Treat reconnect and device-change events as first-class state transitions.

## 5) Confirm Cleanup + Upgrade Posture

- Leave/end session and release helper/client resources.
- Remove listeners to avoid duplicate callbacks on rejoin.
- Re-check SDK version compatibility before deployment updates.

## 6) Quick Probes

- Token issuance and join flow succeed once end-to-end.
- Audio/video publish-subscribe operations complete with expected callbacks.
- Leave/rejoin works without leaked listener or stream state.

## 7) Fast Decision Tree

- Join fails immediately -> invalid/expired token or session field mismatch.
- Media state stuck -> listener binding/order issue or permission/device problem.
- Inconsistent behavior after update -> wrapper/native SDK version mismatch.

## 8) Source Checkpoints

### Official docs

- https://developers.zoom.us/docs/video-sdk/android/
- https://marketplacefront.zoom.us/sdk/custom/android/index.html

### Raw docs in repo

- `tools/zoom-crawler/raw-docs/developers.zoom.us/docs/video-sdk/android/`
- `tools/zoom-crawler/raw-docs/marketplacefront.zoom.us/sdk/video-sdk/android/`
