---
name: zoom-video-sdk-android
description: |
  Zoom Video SDK for Android native apps. Use when building custom Android video experiences
  with full UI control, session tokens, raw media options, and event-driven participant state.
user-invocable: false
triggers:
  - "video sdk android"
  - "zoom video android"
  - "android custom video"
  - "android video session"
---

# Zoom Video SDK (Android)

Use this skill when building Android apps with custom real-time video sessions.

## Start Here

1. [android.md](android.md)
2. [concepts/lifecycle-workflow.md](concepts/lifecycle-workflow.md)
3. [concepts/architecture.md](concepts/architecture.md)
4. [examples/session-join-pattern.md](examples/session-join-pattern.md)
5. [scenarios/high-level-scenarios.md](scenarios/high-level-scenarios.md)
6. [references/android-reference-map.md](references/android-reference-map.md)
7. [references/environment-variables.md](references/environment-variables.md)
8. [references/versioning-and-compatibility.md](references/versioning-and-compatibility.md)
9. [troubleshooting/common-issues.md](troubleshooting/common-issues.md)

## Key Sources

- Docs: https://developers.zoom.us/docs/video-sdk/android/
- API reference: https://marketplacefront.zoom.us/sdk/custom/android/index.html
- Broader guide: [../SKILL.md](../SKILL.md)

## Operations

- [RUNBOOK.md](RUNBOOK.md) - 5-minute preflight and debugging checklist.
