# Android Reference Map

## Docs anchors

- Getting started and integration: https://developers.zoom.us/docs/video-sdk/android/
- API surface index: https://marketplacefront.zoom.us/sdk/custom/android/index.html

## API areas to focus on

- Session lifecycle and join context
- Audio/video helpers
- Participant/user helpers
- Share/chat/command channels
- Raw data interfaces and delegates

## Crawl summary

- Reference pages crawled: 650
- Docs pages crawled: 23 (22 markdown files persisted)
