# Android High-Level Scenarios

## 1. Telehealth mobile room

- Patient and provider join by appointment topic.
- App renders role-specific controls (mute/video/share).

## 2. Creator live session app

- Host/co-host moderation controls with hand-raise queue.
- Event-driven participant tile updates.

## 3. Support escalation with media

- Customer support app escalates from chat to live video.
- Session context and metadata carried from CRM record.

## 4. Field operations collaboration

- On-site staff share camera feed to remote experts.
- Capture optional snapshots/logging using event timeline.

## 5. Education small-group Android client

- Dynamic layouts for active speaker and breakout-like flows.
- Local recording policy and consent state surfaced in UI.
