# Video SDK Flutter 5-Minute Preflight Runbook

Use this before deep debugging.

## Skill Doc Standard Note

- Skill entrypoint is `SKILL.md`.
- This runbook is an operational convention (recommended), not a required skill file.
- SDK/API names can drift by version; validate current names against docs/raw-docs before release.

## 1) Confirm Integration Surface

- Confirm this is a Video SDK custom session flow for Flutter (not Meeting SDK).
- Verify UI/state are driven by session events, not meeting semantics.
- Wrapper platforms require JS/native bridge synchronization checks.

## 2) Confirm Required Credentials

- Video SDK app credentials (SDK Key/Secret) stored server-side.
- Backend-generated session JWT token.
- Session fields (`sessionName`, `userName`, role type) resolved before join.

## 3) Confirm Lifecycle Order

1. Initialize SDK client/context and register event listeners.
2. Generate/fetch session token from backend.
3. Join session and establish media streams.
4. Handle participant/media/control events during active session.

## 4) Confirm Event/State Handling

- Keep participant state keyed by user/session IDs.
- Reconcile subscribe/unsubscribe transitions for video/audio/share streams.
- Treat reconnect and device-change events as first-class state transitions.

## 5) Confirm Cleanup + Upgrade Posture

- Leave/end session and release helper/client resources.
- Remove listeners to avoid duplicate callbacks on rejoin.
- Re-check SDK version compatibility before deployment updates.

## 6) Quick Probes

- Token issuance and join flow succeed once end-to-end.
- Audio/video publish-subscribe operations complete with expected callbacks.
- Leave/rejoin works without leaked listener or stream state.

## 7) Fast Decision Tree

- Join fails immediately -> invalid/expired token or session field mismatch.
- Media state stuck -> listener binding/order issue or permission/device problem.
- Inconsistent behavior after update -> wrapper/native SDK version mismatch.

## 8) Source Checkpoints

### Official docs

- https://developers.zoom.us/docs/video-sdk/flutter/
- https://marketplacefront.zoom.us/sdk/custom/flutter/index.html

### Raw docs in repo

- `raw-docs/developers.zoom.us/docs/video-sdk/flutter/`
- `raw-docs/marketplacefront.zoom.us/sdk/video-sdk/flutter/`
