# High-Level Scenarios

## 1. Custom mobile collaboration room

- Teams join named sessions in branded Flutter UI.
- Use chat, command channel, and share helpers for collaboration.

## 2. Telehealth or support session app

- Session token issued by backend per appointment.
- App controls audio/video with strict permission and consent flows.

## 3. Live class / cohort experience

- Instructor-hosted session with participant management.
- Optional transcription and cloud recording control.

## 4. Event companion app

- Lightweight mobile client for live events.
- Uses live stream/session status and quality telemetry for UX adaptation.
