# Module Map

## Core

- `native_zoom_videosdk` (session join/leave/init)
- `native_zoom_videosdk_event_listener` (EventType constants)

## Media and session helpers

- audio/video/share helpers
- chat helper and command channel
- user/session helpers
- recording/live stream/live transcription helpers
- subsession, whiteboard, virtual background, phone/CRC helpers

## Models / enums

- status enums (recording, live stream, network, device)
- error enums and failure reasons
- session quality/statistics objects
