# Official Sources

Primary sources used for this skill:

- Zoom docs: https://developers.zoom.us/docs/video-sdk/flutter/
- Zoom Flutter API reference: https://marketplacefront.zoom.us/sdk/custom/flutter/index.html
- Zoom Flutter quickstart repo: https://github.com/zoom/videosdk-flutter-quickstart
- Local package archive analysis (Flutter Video SDK zip)

Crawled snapshots:

- `skills/raw-docs/developers.zoom.us/docs/video-sdk/flutter/`
- `skills/raw-docs/marketplacefront.zoom.us/sdk/video-sdk/flutter/`
