# Video SDK iOS 5-Minute Preflight Runbook

Use this before deep debugging.

## Skill Doc Standard Note

- Skill entrypoint is `SKILL.md`.
- This runbook is an operational convention (recommended), not a required skill file.
- SDK/API names can drift by version; validate current names against docs/raw-docs before release.

## 1) Confirm Integration Surface

- Confirm this is a Video SDK custom session flow for iOS (not Meeting SDK).
- Verify UI/state are driven by session events, not meeting semantics.
- Wrapper platforms require JS/native bridge synchronization checks.

## 2) Confirm Required Credentials

- Video SDK app credentials (SDK Key/Secret) stored server-side.
- Backend-generated session JWT token.
- Session fields (`sessionName`, `userName`, role type) resolved before join.

## 3) Confirm Lifecycle Order

1. Initialize SDK client/context and register event listeners.
2. Generate/fetch session token from backend.
3. Join session and establish media streams.
4. Handle participant/media/control events during active session.

## 4) Confirm Event/State Handling

- Keep participant state keyed by user/session IDs.
- Reconcile subscribe/unsubscribe transitions for video/audio/share streams.
- Treat reconnect and device-change events as first-class state transitions.

## 5) Confirm Cleanup + Upgrade Posture

- Leave/end session and release helper/client resources.
- Remove listeners to avoid duplicate callbacks on rejoin.
- Re-check SDK version compatibility before deployment updates.

## 6) Quick Probes

- Token issuance and join flow succeed once end-to-end.
- Audio/video publish-subscribe operations complete with expected callbacks.
- Leave/rejoin works without leaked listener or stream state.

## 7) Fast Decision Tree

- Join fails immediately -> invalid/expired token or session field mismatch.
- Media state stuck -> listener binding/order issue or permission/device problem.
- Inconsistent behavior after update -> wrapper/native SDK version mismatch.

## 8) Source Checkpoints

### Official docs

- https://developers.zoom.us/docs/video-sdk/ios/
- https://marketplacefront.zoom.us/sdk/custom/ios/annotated.html

### Raw docs in repo

- `tools/zoom-crawler/raw-docs/developers.zoom.us/docs/video-sdk/ios/`
- `tools/zoom-crawler/raw-docs/marketplacefront.zoom.us/sdk/video-sdk/ios/`
