---
name: zoom-video-sdk-ios
description: |
  Zoom Video SDK for iOS native apps. Use when building custom iOS video sessions with
  full UI control, token-based session auth, and event-driven media/participant flows.
user-invocable: false
triggers:
  - "video sdk ios"
  - "zoom video ios"
  - "ios custom video"
  - "xcframework video sdk"
  - "ios video session"
---

# Zoom Video SDK (iOS)

Use this skill when building custom iOS video session experiences.

## Start Here

1. [ios.md](ios.md)
2. [concepts/lifecycle-workflow.md](concepts/lifecycle-workflow.md)
3. [concepts/architecture.md](concepts/architecture.md)
4. [examples/session-join-pattern.md](examples/session-join-pattern.md)
5. [scenarios/high-level-scenarios.md](scenarios/high-level-scenarios.md)
6. [references/ios-reference-map.md](references/ios-reference-map.md)
7. [references/environment-variables.md](references/environment-variables.md)
8. [references/versioning-and-compatibility.md](references/versioning-and-compatibility.md)
9. [troubleshooting/common-issues.md](troubleshooting/common-issues.md)

## Key Sources

- Docs: https://developers.zoom.us/docs/video-sdk/ios/
- API reference: https://marketplacefront.zoom.us/sdk/custom/ios/annotated.html
- Broader guide: [../SKILL.md](../SKILL.md)

## Operations

- [RUNBOOK.md](RUNBOOK.md) - 5-minute preflight and debugging checklist.
