# iOS Environment Variables

| Variable | Required | Used for | Where to find |
| --- | --- | --- | --- |
| `ZOOM_VIDEO_SDK_KEY` | Yes | Video SDK app credential pair | Zoom Marketplace -> Video SDK app -> App Credentials |
| `ZOOM_VIDEO_SDK_SECRET` | Yes (server only) | JWT signing for Video SDK token | Zoom Marketplace -> Video SDK app -> App Credentials |
| `VIDEO_SDK_TOKEN_ENDPOINT` | Yes | Token fetch endpoint used by iOS app | Your backend config |
| `VIDEO_SDK_SESSION_NAME` | Runtime | Session/topic identifier | Generated by application workflow |
| `VIDEO_SDK_USER_NAME` | Runtime | Session display name | Derived from app identity/profile |

## Runtime-only values

- `VIDEO_SDK_TOKEN` is generated backend-side and sent to app for join.
