# iOS Reference Map

## Docs anchors

- Integration docs: https://developers.zoom.us/docs/video-sdk/ios/
- API class index: https://marketplacefront.zoom.us/sdk/custom/ios/annotated.html

## API areas to focus on

- Session lifecycle + context models
- Delegate callbacks for participant/media state
- Audio/video/share helpers
- Chat/command and advanced control surfaces

## Crawl summary

- Reference pages crawled: 324
- Docs pages crawled: 23 (22 markdown files persisted)
