# iOS High-Level Scenarios

## 1. Concierge mobile sessions

- Branded iOS consultation rooms with role-based controls.
- Tight UX around reconnect and network transitions.

## 2. Premium creator rooms

- Host/mod controls, audience visibility rules, and hand raise queue.
- Event-driven participant list and speaker highlights.

## 3. Mobile field diagnostics

- Real-time camera streams to expert reviewer.
- Optional metadata tagging on key media events.

## 4. iOS-first support escalation

- Transition from text support to live video in-app.
- Persist case context while session state changes.

## 5. Training cohorts

- Session templates for cohort classes and facilitator controls.
- Multi-scene layout handling with predictable lifecycle cleanup.
