# Video SDK Linux 5-Minute Preflight Runbook

Use this before deep debugging.

## Skill Doc Standard Note

- Skill entrypoint is `SKILL.md`.
- This runbook is an operational convention (recommended), not a required skill file.
- SDK/API names can drift by version; validate current names against docs/raw-docs before release.

## 1) Confirm Integration Surface

- Confirm this is a Video SDK custom session flow for Linux (not Meeting SDK).
- Verify UI/state are driven by session events, not meeting semantics.
- Wrapper platforms require JS/native bridge synchronization checks.

## 2) Confirm Required Credentials

- Video SDK app credentials (SDK Key/Secret) stored server-side.
- Backend-generated session JWT token.
- Session fields (`sessionName`, `userName`, role type) resolved before join.

## 3) Confirm Lifecycle Order

1. Initialize SDK client/context and register event listeners.
2. Generate/fetch session token from backend.
3. Join session and establish media streams.
4. Handle participant/media/control events during active session.

## 4) Confirm Event/State Handling

- Keep participant state keyed by user/session IDs.
- Reconcile subscribe/unsubscribe transitions for video/audio/share streams.
- Treat reconnect and device-change events as first-class state transitions.

## 5) Confirm Cleanup + Upgrade Posture

- Leave/end session and release helper/client resources.
- Remove listeners to avoid duplicate callbacks on rejoin.
- Re-check SDK version compatibility before deployment updates.

## 6) Quick Probes

- Token issuance and join flow succeed once end-to-end.
- Audio/video publish-subscribe operations complete with expected callbacks.
- Leave/rejoin works without leaked listener or stream state.

## 7) Fast Decision Tree

- Join fails immediately -> invalid/expired token or session field mismatch.
- Media state stuck -> listener binding/order issue or permission/device problem.
- Inconsistent behavior after update -> wrapper/native SDK version mismatch.

## 8) Source Checkpoints

### Official docs

- https://developers.zoom.us/docs/video-sdk/linux/
- https://marketplacefront.zoom.us/sdk/custom/linux/

### Raw docs in repo

- `raw-docs/developers.zoom.us/docs/video-sdk/linux/`
- `raw-docs/marketplacefront.zoom.us/sdk/video-sdk/linux/`
