# Chat (Linux)

Use chat when you need:

- bot commands
- status updates
- control channel for media pipelines

Use this pattern when chat acts as a lightweight control or status channel around your media workflow.
