# Cloud Recording (Video SDK vs Meetings)

Clarify with customers:

- Meeting cloud recordings are managed via Meeting product settings and REST APIs.
- Video SDK sessions have a different lifecycle; some "recording" requests are actually "I want media output".

Use this note when someone asks for "recording" but the real requirement is media output or export behavior in a Video SDK session.
