# Live Streaming (Linux)

Typical pattern:

- capture raw audio/video
- mux/encode as needed
- push to RTMP/WebRTC destination

Use this pattern when you need to relay captured session media to an external live-streaming destination.
