# Qt/GTK Integration (Linux)

For native UI apps:

- integrate SDK init/join into your app lifecycle
- render video into your window surface
- handle threading carefully

Use this pattern when you are embedding the Linux SDK into an existing native desktop UI.
