# Raw Audio Capture (Linux)

Use raw audio capture when you need:

- transcription
- diarization
- audio analytics

Use this pattern when you need a minimal starting point for audio capture and downstream analysis.
