# Raw Video Capture (Linux)

Use raw video capture when you need frames for:

- recording/transcoding
- computer vision
- streaming to a third party

Use this pattern when you need a minimal starting point for frame capture and downstream processing.
