# Transcription (Linux)

Typical pattern:

- capture raw audio per user (if supported)
- feed to ASR
- optionally post results back via chat or external UI

Use this pattern when you need a simple speech-to-text pipeline on top of captured session audio.
