# Virtual Audio/Video (Injection) (Linux)

Use injection when you need a bot participant that:

- plays a pre-recorded clip into the session
- generates audio/video programmatically

Use this pattern when your bot needs to inject generated or prerecorded media into the session.
