# Zoom Video SDK Linux - API Reference

**Source**: https://marketplacefront.zoom.us/sdk/custom/linux/

## Complete Class List

### Core SDK

| Class | Description |
|-------|-------------|
| `IZoomVideoSDK` | Main singleton object - session creation, callbacks, features |
| `IZoomVideoSDKSession` | Session information interface |
| `IZoomVideoSDKDelegate` | Event callbacks for session events |
| `IZoomVideoSDKUser` | User object interface |
| `IZoomVideoSDKUserHelper` | User management helper |

### Raw Data Interfaces

| Class | Description |
|-------|-------------|
| `AudioRawData` | Audio raw data handler (PCM) |
| `YUVRawDataI420` | YUV raw data handler (I420 format) |
| `YUVProcessDataI420` | YUV processing data |
| `IZoomVideoSDKRawDataPipe` | Video/share raw data pipe |
| `IZoomVideoSDKRawDataPipeDelegate` | Video/share raw data sink |
| `IYUVRawDataI420Converter` | I420 YUV converter |

### Virtual Devices

| Class | Description |
|-------|-------------|
| `IZoomVideoSDKVirtualAudioMic` | Virtual audio microphone for injection |
| `IZoomVideoSDKVirtualAudioSpeaker` | Virtual audio speaker for headless |
| `IZoomVideoSDKVideoSource` | Video source for injection |
| `IZoomVideoSDKVideoSourcePreProcessor` | Video preprocessing |
| `IZoomVideoSDKShareSource` | Share source for injection |
| `IZoomVideoSDKSharePreprocessor` | Share preprocessing |

### Senders

| Class | Description |
|-------|-------------|
| `IZoomVideoSDKAudioSender` | Audio raw data sender |
| `IZoomVideoSDKVideoSender` | Video raw data sender |
| `IZoomVideoSDKShareSender` | Share raw data sender |
| `IZoomVideoSDKShareAudioSender` | Share audio sender |
| `IZoomVideoSDKShareAudioSource` | Share audio source |

### Helpers

| Class | Description |
|-------|-------------|
| `IZoomVideoSDKAudioHelper` | Audio controls |
| `IZoomVideoSDKVideoHelper` | Video/camera controls |
| `IZoomVideoSDKShareHelper` | Screen sharing |
| `IZoomVideoSDKChatHelper` | Chat messaging |
| `IZoomVideoSDKRecordingHelper` | Cloud recording |
| `IZoomVideoSDKLiveStreamHelper` | RTMP live streaming |
| `IZoomVideoSDKLiveTranscriptionHelper` | Live transcription |
| `IZoomVideoSDKPhoneHelper` | Phone dial-out |
| `IZoomVideoSDKCmdChannel` | Command channel |
| `IZoomVideoSDKCRCHelper` | CRC helper |
| `IZoomVideoSDKWhiteboardHelper` | Whiteboard |
| `IZoomVideoSDKAnnotationHelper` | Annotations |
| `IZoomVideoSDKNetworkConnectionHelper` | Network connection |
| `IZoomVideoSDKSubSessionHelper` | Subsession helper |
| `IZoomVideoSDKSubSessionManager` | Subsession manager |

### Settings Helpers

| Class | Description |
|-------|-------------|
| `IZoomVideoSDKAudioSettingHelper` | Audio settings |
| `IZoomVideoSDKVideoSettingHelper` | Video settings |
| `IZoomVideoSDKShareSettingHelper` | Share settings |
| `IZoomVideoSDKTestAudioDeviceHelper` | Audio device testing |

### Devices

| Class | Description |
|-------|-------------|
| `IZoomVideoSDKCameraDevice` | Camera device |
| `IZoomVideoSDKMicDevice` | Microphone device |
| `IZoomVideoSDKSpeakerDevice` | Speaker device |
| `IVirtualBackgroundItem` | Virtual background item |

### Streaming

| Class | Description |
|-------|-------------|
| `IZoomVideoSDKIncomingLiveStreamHelper` | Incoming live stream |
| `IZoomVideoSDKBroadcastStreamingController` | Broadcast controller |
| `IZoomVideoSDKBroadcastStreamingViewer` | Broadcast viewer |
| `IZoomVideoSDKBroadcastStreamingAudioCallback` | Broadcast audio callback |
| `IZoomVideoSDKBroadcastStreamingVideoCallback` | Broadcast video callback |

### Session & Messages

| Class | Description |
|-------|-------------|
| `IZoomVideoSDKChatMessage` | Chat message |
| `ILiveTranscriptionLanguage` | Transcription language |
| `ILiveTranscriptionMessageInfo` | Transcription message |
| `IZoomVideoSDKSessionDialInNumberInfo` | Dial-in info |
| `IZoomVideoSDKPhoneSupportCountryInfo` | Phone country info |

### Subsessions

| Class | Description |
|-------|-------------|
| `ISubSessionKit` | Subsession kit |
| `ISubSessionUser` | Subsession user |
| `ISubSessionUserHelpRequestHandler` | Help request handler |
| `IZoomVideoSDKSubSessionParticipant` | Subsession participant |

### File Transfer

| Class | Description |
|-------|-------------|
| `IZoomVideoSDKFileTransferBaseInfo` | File transfer base info |
| `IZoomVideoSDKSendFile` | Send file interface |
| `IZoomVideoSDKReceiveFile` | Receive file interface |

### Handlers

| Class | Description |
|-------|-------------|
| `IZoomVideoSDKPasswordHandler` | Password handler |
| `IZoomVideoSDKRecordingConsentHandler` | Recording consent |
| `IZoomVideoSDKCameraControlRequestHandler` | Camera control requests |
| `IZoomVideoSDKRemoteCameraControlHelper` | Remote camera control |
| `IZoomVideoSDKProxySettingHandler` | Proxy settings |
| `IZoomVideoSDKSSLCertificateInfo` | SSL certificate info |

### Canvas & Actions

| Class | Description |
|-------|-------------|
| `IZoomVideoSDKCanvas` | Video/share canvas |
| `IZoomVideoSDKShareAction` | Share action |
| `IMonitorListBuilder` | Monitor list builder |

### Utilities

| Class | Description |
|-------|-------------|
| `IVideoSDKVector` | SDK vector collection |

---

## Structures

### Initialization

```cpp
struct ZoomVideoSDKInitParams {
    const zchar_t* domain;              // Required: "https://zoom.us"
    bool enableLog;                      // Enable logging
    const zchar_t* logFilePrefix;        // Log file prefix
    ZoomVideoSDKRawDataMemoryMode videoRawDataMemoryMode;
    ZoomVideoSDKRawDataMemoryMode shareRawDataMemoryMode;
    ZoomVideoSDKRawDataMemoryMode audioRawDataMemoryMode;
    bool enableIndirectRawdata;          // Indirect raw data access
    ZoomVideoSDKExtendParams* extendParams; // Extended parameters
};

struct ZoomVideoSDKExtendParams {
    const zchar_t* speakerTestFilePath;
    // Additional extended parameters
};
```

### Session Context

```cpp
struct ZoomVideoSDKSessionContext {
    const zchar_t* sessionName;          // Required
    const zchar_t* sessionPassword;      // Optional
    const zchar_t* userName;             // Required
    const zchar_t* token;                // Required: JWT token
    unsigned int sessionIdleTimeoutMins; // 0 = never timeout, default 40
    bool autoLoadMutliStream;            // Auto-load multiple streams
    
    ZoomVideoSDKVideoOption videoOption;
    ZoomVideoSDKAudioOption audioOption;
    
    IZoomVideoSDKVideoSource* externalVideoSource;
    IZoomVideoSDKVirtualAudioMic* virtualAudioMic;
    IZoomVideoSDKVirtualAudioSpeaker* virtualAudioSpeaker;
    IZoomVideoSDKVideoSourcePreProcessor* preProcessor;
};

struct ZoomVideoSDKVideoOption {
    bool localVideoOn;                   // Start with video on
};

struct ZoomVideoSDKAudioOption {
    bool connect;                        // Connect to audio
    bool mute;                           // Start muted
};
```

### Statistics

```cpp
struct ZoomVideoSDKSessionAudioStatisticInfo {
    int frequency;
    int latency;
    int Jitter;
    float packetLossAvg;
    float packetLossMax;
};

struct ZoomVideoSDKSessionASVStatisticInfo {
    int frame_width;
    int frame_height;
    int fps;
    int latency;
    int Jitter;
    float packetLossAvg;
    float packetLossMax;
};

// Alias
typedef ZoomVideoSDKSessionASVStatisticInfo _SessionASVStatisticInfo;
typedef ZoomVideoSDKSessionAudioStatisticInfo _SessionAudioStatisticInfo;

struct ZoomVideoSDKVideoStatisticInfo {
    int width;
    int height;
    int fps;
    int bps;
};

struct ZoomVideoSDKShareStatisticInfo {
    int width;
    int height;
    int fps;
    int bps;
};
```

### Video/Audio Status

```cpp
struct ZoomVideoSDKVideoStatus {
    bool isOn;
    bool hasSource;
};

struct ZoomVideoSDKAudioStatus {
    bool isMuted;
    bool isAudioConnected;
    ZoomVideoSDKAudioType audioType;
};

struct VideoSourceCapability {
    unsigned int width;
    unsigned int height;
    unsigned int frame;  // FPS
};
```

### Live Streaming

```cpp
struct ZoomVideoSDKLiveStreamParams {
    const zchar_t* streamUrl;           // RTMP URL
    const zchar_t* streamKey;           // Stream key
    const zchar_t* broadcastUrl;        // Broadcast URL
};

struct ZoomVideoSDKLiveStreamSetting {
    // Live stream settings
};

struct IncomingLiveStreamStatus {
    // Incoming stream status
};
```

### Share

```cpp
struct ZoomVideoSDKShareOption {
    bool isWithDeviceAudio;
    bool isOptimizeForSharedVideo;
};

struct ZoomVideoSDKShareCursorData {
    int x;
    int y;
    // Cursor information
};

struct ZoomVideoSDKSharePreprocessParam {
    // Preprocessing parameters
};
```

### File Transfer

```cpp
struct FileTransferProgress {
    unsigned long long transferredSize;
    unsigned long long totalSize;
    float percentage;
};

struct ZoomVideoSDKFileStatus {
    // File transfer status
};
```

### Misc

```cpp
struct ZoomVideoSDKViewSize {
    int width;
    int height;
};

struct tagVideoPreferenceSetting {
    // Video preference settings
};

struct tagProxySettings {
    // Proxy configuration
};

struct InvitePhoneUserInfo {
    const zchar_t* countryCode;
    const zchar_t* phoneNumber;
    const zchar_t* displayName;
};

struct ZoomVideoSDKSteamingJoinContext {
    // Streaming join context
};
```

---

## IZoomVideoSDK (Main Interface)

```cpp
class IZoomVideoSDK {
public:
    // Lifecycle
    virtual ZoomVideoSDKErrors initialize(ZoomVideoSDKInitParams& params) = 0;
    virtual ZoomVideoSDKErrors cleanup() = 0;
    
    // Session management
    virtual IZoomVideoSDKSession* joinSession(ZoomVideoSDKSessionContext& params) = 0;
    virtual ZoomVideoSDKErrors leaveSession(bool end) = 0;
    virtual IZoomVideoSDKSession* getSessionInfo() = 0;
    virtual bool isInSession() = 0;
    
    // Listeners
    virtual void addListener(IZoomVideoSDKDelegate* listener) = 0;
    virtual void removeListener(IZoomVideoSDKDelegate* listener) = 0;
    
    // Helpers
    virtual IZoomVideoSDKAudioHelper* getAudioHelper() = 0;
    virtual IZoomVideoSDKVideoHelper* getVideoHelper() = 0;
    virtual IZoomVideoSDKUserHelper* getUserHelper() = 0;
    virtual IZoomVideoSDKShareHelper* getShareHelper() = 0;
    virtual IZoomVideoSDKRecordingHelper* getRecordingHelper() = 0;
    virtual IZoomVideoSDKLiveStreamHelper* getLiveStreamHelper() = 0;
    virtual IZoomVideoSDKChatHelper* getChatHelper() = 0;
    virtual IZoomVideoSDKCmdChannel* getCmdChannel() = 0;
    virtual IZoomVideoSDKPhoneHelper* getPhoneHelper() = 0;
    virtual IZoomVideoSDKLiveTranscriptionHelper* getLiveTranscriptionHelper() = 0;
    virtual IZoomVideoSDKCRCHelper* getCRCHelper() = 0;
    virtual IZoomVideoSDKWhiteboardHelper* getWhiteboardHelper() = 0;
    virtual IZoomVideoSDKSubSessionHelper* getSubSessionHelper() = 0;
    virtual IZoomVideoSDKIncomingLiveStreamHelper* getIncomingLiveStreamHelper() = 0;
    
    // Settings
    virtual IZoomVideoSDKAudioSettingHelper* getAudioSettingHelper() = 0;
    virtual IZoomVideoSDKVideoSettingHelper* getVideoSettingHelper() = 0;
    virtual IZoomVideoSDKShareSettingHelper* getShareSettingHelper() = 0;
    virtual IZoomVideoSDKTestAudioDeviceHelper* GetAudioDeviceTestHelper() = 0;
    virtual IZoomVideoSDKNetworkConnectionHelper* getNetworkConnectionHelper() = 0;
    
    // Utilities
    virtual const zchar_t* getSDKVersion() = 0;
    virtual const zchar_t* exportLog() = 0;
    virtual ZoomVideoSDKErrors cleanAllExportedLogs() = 0;
};
```

---

## IZoomVideoSDKDelegate (Callbacks)

```cpp
class IZoomVideoSDKDelegate {
public:
    // Session
    virtual void onSessionJoin() = 0;
    virtual void onSessionLeave() = 0;
    virtual void onError(ZoomVideoSDKErrors errorCode, int detailErrorCode) = 0;
    virtual void onSessionNeedPassword(IZoomVideoSDKPasswordHandler* handler) = 0;
    virtual void onSessionPasswordWrong(IZoomVideoSDKPasswordHandler* handler) = 0;
    
    // Users
    virtual void onUserJoin(IZoomVideoSDKUserHelper* pUserHelper,
                           IVideoSDKVector<IZoomVideoSDKUser*>* userList) = 0;
    virtual void onUserLeave(IZoomVideoSDKUserHelper* pUserHelper,
                            IVideoSDKVector<IZoomVideoSDKUser*>* userList) = 0;
    virtual void onUserHostChanged(IZoomVideoSDKUserHelper* pUserHelper,
                                  IZoomVideoSDKUser* pUser) = 0;
    virtual void onUserManagerChanged(IZoomVideoSDKUser* pUser) = 0;
    virtual void onUserNameChanged(IZoomVideoSDKUser* pUser) = 0;
    
    // Video
    virtual void onUserVideoStatusChanged(IZoomVideoSDKVideoHelper* pVideoHelper,
                                         IVideoSDKVector<IZoomVideoSDKUser*>* userList) = 0;
    
    // Audio
    virtual void onUserAudioStatusChanged(IZoomVideoSDKAudioHelper* pAudioHelper,
                                         IVideoSDKVector<IZoomVideoSDKUser*>* userList) = 0;
    virtual void onUserActiveAudioChanged(IZoomVideoSDKAudioHelper* pAudioHelper,
                                         IVideoSDKVector<IZoomVideoSDKUser*>* list) = 0;
    
    // Raw Audio
    virtual void onMixedAudioRawDataReceived(AudioRawData* data_) = 0;
    virtual void onOneWayAudioRawDataReceived(AudioRawData* data_,
                                             IZoomVideoSDKUser* pUser) = 0;
    virtual void onSharedAudioRawDataReceived(AudioRawData* data_) = 0;
    
    // Virtual Speaker
    virtual void onVirtualSpeakerMixedAudioReceived(AudioRawData* data_) = 0;
    virtual void onVirtualSpeakerOneWayAudioReceived(AudioRawData* data_,
                                                    IZoomVideoSDKUser* pUser) = 0;
    virtual void onVirtualSpeakerSharedAudioReceived(AudioRawData* data_) = 0;
    
    // Share
    virtual void onUserShareStatusChanged(IZoomVideoSDKShareHelper* pShareHelper,
                                         IZoomVideoSDKUser* pUser,
                                         IZoomVideoSDKShareAction* pShareAction) = 0;
    
    // Chat
    virtual void onChatNewMessageNotify(IZoomVideoSDKChatHelper* pChatHelper,
                                       IZoomVideoSDKChatMessage* messageItem) = 0;
    virtual void onChatMsgDeleteNotification(IZoomVideoSDKChatHelper* pChatHelper,
                                            const zchar_t* msgID,
                                            ZoomVideoSDKChatMessageDeleteType deleteBy) = 0;
    virtual void onChatPrivilegeChanged(IZoomVideoSDKChatHelper* pChatHelper,
                                       ZoomVideoSDKChatPrivilegeType privilege) = 0;
    
    // Commands
    virtual void onCommandReceived(IZoomVideoSDKUser* sender, const zchar_t* strCmd) = 0;
    virtual void onCommandChannelConnectResult(bool isSuccess) = 0;
    
    // Recording
    virtual void onCloudRecordingStatus(RecordingStatus status,
                                       IZoomVideoSDKRecordingConsentHandler* pHandler) = 0;
    virtual void onUserRecordingConsent(IZoomVideoSDKUser* pUser) = 0;
    virtual void onHostAskUnmute() = 0;
    
    // Live Stream
    virtual void onLiveStreamStatusChanged(IZoomVideoSDKLiveStreamHelper* pLiveStreamHelper,
                                          ZoomVideoSDKLiveStreamStatus status) = 0;
    
    // Live Transcription
    virtual void onLiveTranscriptionStatus(ZoomVideoSDKLiveTranscriptionStatus status) = 0;
    virtual void onLiveTranscriptionMsgReceived(const zchar_t* ltMsg,
                                               IZoomVideoSDKUser* pUser,
                                               ZoomVideoSDKLiveTranscriptionOperationType type) = 0;
    virtual void onLiveTranscriptionMsgInfoReceived(ILiveTranscriptionMessageInfo* messageInfo) = 0;
    virtual void onLiveTranscriptionMsgError(ILiveTranscriptionLanguage* spokenLanguage,
                                            ILiveTranscriptionLanguage* transcriptLanguage) = 0;
    virtual void onOriginalLanguageMsgReceived(ILiveTranscriptionMessageInfo* messageInfo) = 0;
    
    // Phone
    virtual void onInviteByPhoneStatus(PhoneStatus status, PhoneFailedReason reason) = 0;
    virtual void onCalloutJoinSuccess(IZoomVideoSDKUser* pUser, const zchar_t* phoneNumber) = 0;
    
    // Camera Control
    virtual void onCameraControlRequestResult(IZoomVideoSDKUser* pUser, bool isApproved) = 0;
    virtual void onCameraControlRequestReceived(IZoomVideoSDKUser* pUser,
                                               ZoomVideoSDKCameraControlRequestType requestType,
                                               IZoomVideoSDKCameraControlRequestHandler* handler) = 0;
    
    // Multi-Camera
    virtual void onMultiCameraStreamStatusChanged(ZoomVideoSDKMultiCameraStreamStatus status,
                                                 IZoomVideoSDKUser* pUser,
                                                 IZoomVideoSDKRawDataPipe* pVideoPipe) = 0;
    
    // Devices
    virtual void onMicSpeakerVolumeChanged(unsigned int micVolume,
                                          unsigned int speakerVolume) = 0;
    virtual void onAudioDeviceStatusChanged(ZoomVideoSDKAudioDeviceType type,
                                           ZoomVideoSDKAudioDeviceStatus status) = 0;
    virtual void onTestMicStatusChanged(ZoomVideoSDK_TESTMIC_STATUS status) = 0;
    virtual void onSelectedAudioDeviceChanged() = 0;
    virtual void onCameraListChanged() = 0;
    
    // Network
    virtual void onUserVideoNetworkStatusChanged(ZoomVideoSDKNetworkStatus status,
                                                IZoomVideoSDKUser* pUser) = 0;
    virtual void onProxyDetectComplete() = 0;
    virtual void onProxySettingNotification(IZoomVideoSDKProxySettingHandler* handler) = 0;
    virtual void onSSLCertVerifiedFailNotification(IZoomVideoSDKSSLCertificateInfo* info) = 0;
    
    // CRC
    virtual void onCallCRCDeviceStatusChanged(ZoomVideoSDKCRCCallStatus status) = 0;
    
    // Canvas
    virtual void onVideoCanvasSubscribeFail(ZoomVideoSDKSubscribeFailReason fail_reason,
                                           IZoomVideoSDKUser* pUser, void* handle) = 0;
    virtual void onShareCanvasSubscribeFail(ZoomVideoSDKSubscribeFailReason fail_reason,
                                           IZoomVideoSDKUser* pUser, void* handle) = 0;
    
    // Annotations
    virtual void onAnnotationHelperCleanUp(IZoomVideoSDKAnnotationHelper* helper) = 0;
    virtual void onAnnotationPrivilegeChange(IZoomVideoSDKUser* pUser, bool enable) = 0;
    virtual void onAnnotationHelperActived(void* handle) = 0;
    
    // Video Alpha Channel
    virtual void onVideoAlphaChannelStatusChanged(bool isAlphaModeOn) = 0;
    
    // File Transfer
    virtual void onSendFileStatus(IZoomVideoSDKSendFile* file,
                                 const FileTransferStatus& status) = 0;
    virtual void onReceiveFileStatus(IZoomVideoSDKReceiveFile* file,
                                    const FileTransferStatus& status) = 0;
};
```

---

## Raw Data Interfaces

### AudioRawData

```cpp
class AudioRawData {
public:
    virtual char* GetBuffer() = 0;           // PCM 16-bit buffer
    virtual unsigned int GetBufferLen() = 0; // Buffer length in bytes
    virtual unsigned int GetSampleRate() = 0;// Sample rate (Hz)
    virtual unsigned int GetChannelNum() = 0;// Channels (1=mono, 2=stereo)
    virtual unsigned long long GetTimeStamp() = 0;
};
```

### YUVRawDataI420

```cpp
class YUVRawDataI420 {
public:
    virtual char* GetYBuffer() = 0;
    virtual char* GetUBuffer() = 0;
    virtual char* GetVBuffer() = 0;
    virtual char* GetAlphaBuffer() = 0;      // Optional alpha channel
    virtual char* GetBuffer() = 0;           // Full YUV buffer
    virtual unsigned int GetBufferLen() = 0;
    virtual unsigned int GetStreamWidth() = 0;
    virtual unsigned int GetStreamHeight() = 0;
    virtual unsigned int GetRotation() = 0;  // 0, 90, 180, 270
    virtual unsigned long long GetSourceID() = 0;
    virtual unsigned long long GetTimeStamp() = 0;
    virtual bool IsLimitedI420() = 0;
    
    // Reference counting
    virtual bool CanAddRef() = 0;
    virtual bool AddRef() = 0;
    virtual int Release() = 0;
};
```

### IZoomVideoSDKRawDataPipeDelegate

```cpp
class IZoomVideoSDKRawDataPipeDelegate {
public:
    virtual void onRawDataFrameReceived(YUVRawDataI420* data) = 0;
    virtual void onRawDataStatusChanged(RawDataStatus status) = 0;
};

enum RawDataStatus {
    RawData_On,
    RawData_Off
};
```

---

## Virtual Device Interfaces

### IZoomVideoSDKVirtualAudioMic

```cpp
class IZoomVideoSDKVirtualAudioMic {
public:
    virtual void onMicInitialize(IZoomVideoSDKAudioSender* sender) = 0;
    virtual void onMicStartSend() = 0;
    virtual void onMicStopSend() = 0;
    virtual void onMicUninitialized() = 0;
};

class IZoomVideoSDKAudioSender {
public:
    virtual ZoomVideoSDKErrors Send(char* data,
                                   unsigned int dataLength,
                                   int sampleRate) = 0;
};
```

### IZoomVideoSDKVirtualAudioSpeaker

```cpp
class IZoomVideoSDKVirtualAudioSpeaker {
public:
    virtual void onVirtualSpeakerMixedAudioReceived(AudioRawData* data_) = 0;
    virtual void onVirtualSpeakerOneWayAudioReceived(AudioRawData* data_,
                                                    IZoomVideoSDKUser* pUser) = 0;
    virtual void onVirtualSpeakerSharedAudioReceived(AudioRawData* data_) = 0;
};
```

### IZoomVideoSDKVideoSource

```cpp
class IZoomVideoSDKVideoSource {
public:
    virtual void onInitialize(IZoomVideoSDKVideoSender* sender,
                             IVideoSDKVector<VideoSourceCapability>* supportCapList,
                             VideoSourceCapability& suggestCap) = 0;
    virtual void onPropertyChange(IVideoSDKVector<VideoSourceCapability>* supportCapList,
                                 VideoSourceCapability suggestCap) = 0;
    virtual void onStartSend() = 0;
    virtual void onStopSend() = 0;
    virtual void onUninitialized() = 0;
};

class IZoomVideoSDKVideoSender {
public:
    virtual ZoomVideoSDKErrors sendVideoFrame(char* frameBuffer,
                                             int width, int height,
                                             int frameLength,
                                             int rotation) = 0;
    // Alternative with Y, U, V planes
    virtual ZoomVideoSDKErrors sendVideoFrame(char* yBuffer, char* uBuffer, char* vBuffer,
                                             int width, int height,
                                             int frameLength,
                                             int rotation) = 0;
};
```

### IZoomVideoSDKShareSource

```cpp
class IZoomVideoSDKShareSource {
public:
    virtual void onShareSendStarted(IZoomVideoSDKShareSender* pSender) = 0;
    virtual void onShareSendStopped() = 0;
};

class IZoomVideoSDKShareSender {
public:
    virtual ZoomVideoSDKErrors sendShareFrame(char* frameBuffer,
                                             int width, int height,
                                             int frameLength) = 0;
    virtual ZoomVideoSDKErrors sendShareFrame(char* yBuffer, char* uBuffer, char* vBuffer,
                                             int width, int height,
                                             int frameLength,
                                             int rotation) = 0;
};
```

---

## Enumerations

### ZoomVideoSDKErrors

```cpp
enum ZoomVideoSDKErrors {
    ZoomVideoSDKErrors_Success = 0,
    ZoomVideoSDKErrors_Wrong_Usage = 1,
    ZoomVideoSDKErrors_Internal_Error = 2,
    ZoomVideoSDKErrors_Uninitialize = 3,
    ZoomVideoSDKErrors_Memory_Error = 4,
    ZoomVideoSDKErrors_Load_Module_Error = 5,
    ZoomVideoSDKErrors_UnLoad_Module_Error = 6,
    ZoomVideoSDKErrors_Invalid_Parameter = 7,
    ZoomVideoSDKErrors_Call_Too_Frequently = 8,
    ZoomVideoSDKErrors_No_Impl = 9,
    ZoomVideoSDKErrors_Dont_Support_Feature = 10,
    ZoomVideoSDKErrors_Unknown = 100,
    
    // Auth errors (1000+)
    ZoomVideoSDKErrors_Auth_Error = 1001,
    ZoomVideoSDKErrors_Auth_Empty_Key_or_Secret = 1002,
    ZoomVideoSDKErrors_Auth_Wrong_Key_or_Secret = 1003,
    ZoomVideoSDKErrors_Auth_DoesNot_Support_SDK = 1004,
    ZoomVideoSDKErrors_Auth_Disable_SDK = 1005,
    
    // Session errors (3000+)
    ZoomVideoSDKErrors_Session_Join_Failed = 3001,
    ZoomVideoSDKErrors_Session_No_Rights = 3002,
    ZoomVideoSDKErrors_Session_Already_In_Progress = 3003,
    ZoomVideoSDKErrors_Session_Dont_Support_SessionType = 3004,
    ZoomVideoSDKErrors_Session_Reconnecting = 3005,
    ZoomVideoSDKErrors_Session_Disconnecting = 3006,
    ZoomVideoSDKErrors_Session_Not_Started = 3007,
    ZoomVideoSDKErrors_Session_Need_Password = 3008,
    ZoomVideoSDKErrors_Session_Password_Wrong = 3009,
    ZoomVideoSDKErrors_Session_Remote_DB_Error = 3010,
    ZoomVideoSDKErrors_Session_Invalid_Param = 3011,
    
    // Audio/Video errors
    ZoomVideoSDKErrors_Session_Audio_Error = 4001,
    ZoomVideoSDKErrors_Session_Audio_No_Microphone = 4002,
    ZoomVideoSDKErrors_Session_Video_Error = 5001,
    ZoomVideoSDKErrors_Session_Video_Device_Error = 5002,
    
    // Share errors
    ZoomVideoSDKErrors_Session_Share_Error = 6001,
    ZoomVideoSDKErrors_Session_Share_Module_Not_Ready = 6002,
    ZoomVideoSDKErrors_Session_Share_You_Are_Not_Sharing = 6003,
    ZoomVideoSDKErrors_Session_Share_Type_Is_Not_Support = 6004,
    ZoomVideoSDKErrors_Session_Share_Internal_Error = 6005,
    
    ZoomVideoSDKErrors_Dont_Support_Multi_Stream_Video_User = 7001,
};
```

### Resolution Options

```cpp
enum ZoomVideoSDKResolution {
    ZoomVideoSDKResolution_90P,
    ZoomVideoSDKResolution_180P,
    ZoomVideoSDKResolution_360P,
    ZoomVideoSDKResolution_720P,
    ZoomVideoSDKResolution_1080P
};
```

### Recording Status

```cpp
enum RecordingStatus {
    Recording_Start,
    Recording_Stop,
    Recording_Pause,
    Recording_Connecting,
    Recording_DiskFull
};
```

### Memory Mode

```cpp
enum ZoomVideoSDKRawDataMemoryMode {
    ZoomVideoSDKRawDataMemoryModeStack,
    ZoomVideoSDKRawDataMemoryModeHeap
};
```

---

## Essential Headers

```cpp
#include "zoom_video_sdk_api.h"              // CreateZoomVideoSDKObj, DestroyZoomVideoSDKObj
#include "zoom_video_sdk_interface.h"        // IZoomVideoSDK
#include "zoom_video_sdk_delegate_interface.h" // IZoomVideoSDKDelegate
#include "zoom_video_sdk_def.h"              // Structures, enums
#include "zoom_video_sdk_platform.h"         // Platform definitions
#include "zoom_sdk_raw_data_def.h"           // Raw data types

// Helpers
#include "helpers/zoom_video_sdk_user_helper_interface.h"
#include "helpers/zoom_video_sdk_audio_helper_interface.h"
#include "helpers/zoom_video_sdk_video_helper_interface.h"
#include "helpers/zoom_video_sdk_share_helper_interface.h"
#include "helpers/zoom_video_sdk_chat_helper_interface.h"
#include "helpers/zoom_video_sdk_recording_helper_interface.h"
#include "helpers/zoom_video_sdk_livestream_helper_interface.h"
#include "helpers/zoom_video_sdk_livetranscription_helper_interface.h"
#include "helpers/zoom_video_sdk_cmd_channel_interface.h"
#include "helpers/zoom_video_sdk_phone_helper_interface.h"
#include "helpers/zoom_video_sdk_audio_send_rawdata_interface.h"
#include "helpers/zoom_video_sdk_video_source_helper_interface.h"
```

---

## Additional Resources

- **Official Docs**: https://developers.zoom.us/docs/video-sdk/linux/
- **API Reference**: https://marketplacefront.zoom.us/sdk/custom/linux/
- **Sample Code**: https://github.com/zoom/videosdk-linux-raw-recording-sample
- **Dev Forum**: https://devforum.zoom.us
