---
name: zoom-video-sdk-macos
description: |
  Zoom Video SDK for macOS native desktop apps. Use when building custom macOS video sessions
  with native UI control, tokenized join, and desktop-oriented media/device workflows.
user-invocable: false
triggers:
  - "video sdk macos"
  - "zoom video mac"
  - "macos custom video"
  - "mac desktop video sdk"
  - "video sdk cocoa"
---

# Zoom Video SDK (macOS)

Use this skill when building custom macOS desktop video session apps.

## Start Here

1. [macos.md](macos.md)
2. [concepts/lifecycle-workflow.md](concepts/lifecycle-workflow.md)
3. [concepts/architecture.md](concepts/architecture.md)
4. [examples/session-join-pattern.md](examples/session-join-pattern.md)
5. [scenarios/high-level-scenarios.md](scenarios/high-level-scenarios.md)
6. [references/macos-reference-map.md](references/macos-reference-map.md)
7. [references/environment-variables.md](references/environment-variables.md)
8. [references/versioning-and-compatibility.md](references/versioning-and-compatibility.md)
9. [troubleshooting/common-issues.md](troubleshooting/common-issues.md)

## Key Sources

- Docs: https://developers.zoom.us/docs/video-sdk/macos/
- API reference: https://marketplacefront.zoom.us/sdk/custom/macos/annotated.html
- Broader guide: [../SKILL.md](../SKILL.md)

## Operations

- [RUNBOOK.md](RUNBOOK.md) - 5-minute preflight and debugging checklist.
