# macOS Environment Variables

| Variable | Required | Used for | Where to find |
| --- | --- | --- | --- |
| `ZOOM_VIDEO_SDK_KEY` | Yes | Video SDK app credential pair | Zoom Marketplace -> Video SDK app -> App Credentials |
| `ZOOM_VIDEO_SDK_SECRET` | Yes (server only) | JWT signing for Video SDK token | Zoom Marketplace -> Video SDK app -> App Credentials |
| `VIDEO_SDK_TOKEN_ENDPOINT` | Yes | Desktop app token fetch URL | Your backend deployment config |
| `VIDEO_SDK_SESSION_NAME` | Runtime | Session/topic identifier | Generated by your app workflow |
| `VIDEO_SDK_USER_NAME` | Runtime | Display name in session | Application user profile |

## Runtime-only values

- `VIDEO_SDK_TOKEN` is server-generated and short-lived.
