# macOS Reference Map

## Docs anchors

- Integration docs: https://developers.zoom.us/docs/video-sdk/macos/
- API class index: https://marketplacefront.zoom.us/sdk/custom/macos/annotated.html

## API areas to focus on

- Session context and lifecycle
- Video/audio/share helpers
- Delegate/event callback contracts
- Chat/command and auxiliary helpers

## Crawl summary

- Reference pages crawled: 242
- Docs pages crawled: 21 (20 markdown files persisted)
