# Module Map

## Core wrapper

- `native/ZoomVideoSdk`
- provider/hooks modules (`ZoomVideoSdkProvider`, `hooks/useZoom`, `hooks/useSdkHandler`, `hooks/useSdkEventListener`)

## Helpers

- session/user helpers
- audio/video/share helpers
- chat + command channel
- recording/live stream/live transcription
- phone/CRC/annotation/subsession helpers

## Types and enums

- join/init config types
- event enum/type map
- error/status/permission/resolution enums
