# Official Sources

Primary sources used for this skill:

- Zoom docs: https://developers.zoom.us/docs/video-sdk/react-native/
- Zoom reference: https://marketplacefront.zoom.us/sdk/custom/reactnative/index.html
- Zoom quickstart repo: https://github.com/zoom/videosdk-reactnative-quickstart
- Local package archive analysis (react-native video sdk zip)

Crawled snapshots:

- `skills/raw-docs/developers.zoom.us/docs/video-sdk/react-native/`
- `skills/raw-docs/marketplacefront.zoom.us/sdk/video-sdk/reactnative/`
