---
name: zoom-video-sdk-unity
description: |
  Zoom Video SDK for Unity wrapper integrations. Use when building custom Unity-based
  video session experiences and mapping Unity scene/UI state to Video SDK events.
user-invocable: false
triggers:
  - "video sdk unity"
  - "zoom unity sdk"
  - "unity custom video"
  - "unity video session"
  - "unity video wrapper"
---

# Zoom Video SDK (Unity)

Use this skill when building Unity apps that integrate Zoom Video SDK wrapper APIs.

## Start Here

1. [unity.md](unity.md)
2. [concepts/lifecycle-workflow.md](concepts/lifecycle-workflow.md)
3. [concepts/architecture.md](concepts/architecture.md)
4. [examples/session-join-pattern.md](examples/session-join-pattern.md)
5. [scenarios/high-level-scenarios.md](scenarios/high-level-scenarios.md)
6. [references/unity-reference-map.md](references/unity-reference-map.md)
7. [references/environment-variables.md](references/environment-variables.md)
8. [references/versioning-and-compatibility.md](references/versioning-and-compatibility.md)
9. [troubleshooting/common-issues.md](troubleshooting/common-issues.md)

## Key Sources

- Docs: https://developers.zoom.us/docs/video-sdk/unity/
- API reference: https://marketplacefront.zoom.us/sdk/custom/unity/index.html
- Broader guide: [../SKILL.md](../SKILL.md)

## Operations

- [RUNBOOK.md](RUNBOOK.md) - 5-minute preflight and debugging checklist.
