# Unity Reference Map

## Docs anchors

- Integration docs: https://developers.zoom.us/docs/video-sdk/unity/
- API reference index: https://marketplacefront.zoom.us/sdk/custom/unity/index.html

## API areas to focus on

- Core SDK wrapper classes
- Session context/init params
- Audio/video helper wrappers
- Delegate/event interfaces for participant/media state

## Crawl summary

- Reference pages crawled: 98
- Docs pages crawled: 6 (5 markdown files persisted)
