# Video SDK Web 5-Minute Preflight Runbook

Use this before deep debugging.

## Skill Doc Standard Note

- Skill entrypoint is `SKILL.md`.
- This runbook is an operational convention (recommended), not a required skill file.
- SDK/API names can drift by version; validate current names against docs/raw-docs before release.

## 1) Confirm Integration Surface

- Confirm this is a Video SDK custom session flow for Web (not Meeting SDK).
- Verify UI/state are driven by session events, not meeting semantics.
- Wrapper platforms require JS/native bridge synchronization checks.

## 2) Confirm Required Credentials

- Video SDK app credentials (SDK Key/Secret) stored server-side.
- Backend-generated session JWT token.
- Session fields (`sessionName`, `userName`, role type) resolved before join.

## 3) Confirm Lifecycle Order

1. Initialize SDK client/context and register event listeners.
2. Generate/fetch session token from backend.
3. Join session and establish media streams.
4. Handle participant/media/control events during active session.

## 4) Confirm Event/State Handling

- Keep participant state keyed by user/session IDs.
- Reconcile subscribe/unsubscribe transitions for video/audio/share streams.
- Treat reconnect and device-change events as first-class state transitions.

## 5) Confirm Cleanup + Upgrade Posture

- Leave/end session and release helper/client resources.
- Remove listeners to avoid duplicate callbacks on rejoin.
- Re-check SDK version compatibility before deployment updates.

## 6) Quick Probes

- Token issuance and join flow succeed once end-to-end.
- Audio/video publish-subscribe operations complete with expected callbacks.
- Leave/rejoin works without leaked listener or stream state.

## 7) Fast Decision Tree

- Join fails immediately -> invalid/expired token or session field mismatch.
- Media state stuck -> listener binding/order issue or permission/device problem.
- Inconsistent behavior after update -> wrapper/native SDK version mismatch.

## 8) Source Checkpoints

## 9) Field Pitfalls (Custom Flows)

- For waiting-room -> main-session transfers and browser/CSP edge cases, review:
  - `troubleshooting/common-issues.md` (section: "Real-World Integration Pitfalls (Custom Waiting Room Flows)")

### Official docs

- https://developers.zoom.us/docs/video-sdk/web/
- https://marketplacefront.zoom.us/sdk/custom/web/modules.html

### Raw docs in repo

- `raw-docs/developers.zoom.us/docs/video-sdk/web/`
- `raw-docs/marketplacefront.zoom.us/sdk/video-sdk/web/`
