# Android WebView Lifecycle

1. Build intent with URL and policy flags.
2. Configure WebView (`JavaScriptEnabled`, optional multi-window support).
3. Inject user context config before page interaction.
4. Inject bridge script on `zoomCampaignSdk:ready`.
5. Handle callbacks via `@JavascriptInterface`.
6. Route URL actions and handoff payloads.
7. Close view and clean references on exit.
