# Android Reference Map

## Core Docs

- Get started: https://developers.zoom.us/docs/virtual-agent/android/get-started/
- Integration scenarios: https://developers.zoom.us/docs/virtual-agent/android/integration-scenarios/
- JavaScript events: https://developers.zoom.us/docs/virtual-agent/android/javascript-events/
- Resources: https://developers.zoom.us/docs/virtual-agent/android/resources/

## Observed Sample Patterns

- Java and Kotlin implementations follow the same bridge contract.
- Bridge command routing centers around `commonHandler` JSON payloads.
- `support_handoff` events are emitted from JS and consumed in native layer.
