# iOS Reference Map

## Core Docs

- Get started: https://developers.zoom.us/docs/virtual-agent/ios/get-started/
- Integration scenarios: https://developers.zoom.us/docs/virtual-agent/ios/integration-scenarios/
- JavaScript events: https://developers.zoom.us/docs/virtual-agent/ios/javascript-events/
- Resources: https://developers.zoom.us/docs/virtual-agent/ios/resources/

## Observed Sample Patterns

- Objective-C and Swift variants expose equivalent bridge behavior.
- Message handler constants in sample code still use legacy naming.
- URL routing policy is split between delegate interception and message-handler command processing.
