# Web Reference Map

## Core Docs

- Get started: https://developers.zoom.us/docs/virtual-agent/web/get-started/
- Chat embed: https://developers.zoom.us/docs/virtual-agent/web/chat/
- Campaign controls: https://developers.zoom.us/docs/virtual-agent/web/campaigns/
- SDK reference: https://developers.zoom.us/docs/virtual-agent/web/reference/

## Operational Notes

- Campaign mode supports central admin routing and lower app-code churn.
- Entry ID mode can increase friction and should be selective.
- Keep script host, CSP, and environment alignment (`us01`/`eu01`) in preflight checks.
